# Manage mods for your organization
Source: https://code.claude.com/docs/en/plugins/mods/admin

Control Claude Code mods with managed settings: stop user-installed mods, allow only your own, review what a mod can do, and enforce policy with your own mod.

A [mod](/docs/en/plugins/mods/overview) is a plugin that runs code inside Claude Code with the permissions of the user who installed it. Mods aren't sandboxed. Through [managed settings](/docs/en/managed-settings), you decide whether mods run on your users' machines, which ones, and in what order. You can also install a mod of your own that watches or refuses what other mods do.

This page is for the person who deploys managed settings for Claude Code, whether as a file, through MDM, or from the claude.ai admin console. Mods are on by default in Claude Code v2.1.286 and later. Start with the section that matches what you came to do:

* **Keep users' own mods out, with or without mods of your own**: [Stop user-installed mods from loading](#stop-user-installed-mods-from-loading)
* **See what your users get when you change nothing**: [Know what happens by default](#know-what-happens-by-default)
* **Leave mods on with other limits**: [Choose how much to allow](#choose-how-much-to-allow)

> [!NOTE]
>
> These cases are covered on other pages:
>
> * **You haven't deployed managed settings before**: start with [Deploy managed settings](/docs/en/managed-settings)
> * **You want to control which plugins users can install**: see [Manage plugins for your organization](/docs/en/plugins/org)

## Stop user-installed mods from loading

To refuse users' mods, set the `allowManagedModsOnly` option on the [built-in guard](#know-what-happens-by-default), a policy mod that Claude Code loads ahead of every mod a user installs. The option goes in managed settings under `pluginConfigs`, keyed by `cc-plugin-sec-default@builtin`:

```json managed-settings.json theme={null}
{
  "pluginConfigs": {
    "cc-plugin-sec-default@builtin": {
      "options": {
        "allowManagedModsOnly": true
      }
    }
  }
}
```

With the option set in managed settings:

* **The guard refuses these mods**: a mod in a plugin only the user enabled, a mod loaded with `--plugin-dir`, and a mod [Claude wrote during a session](/docs/en/plugins/mods/create#ask-claude-for-a-mod)
* **Your organization's mods still run**: a mod that [counts as your organization's](#install-your-organizations-mods) isn't checked. Every other mod counts as a user's and is refused. That includes a mod your organization turns on for its members on claude.ai. If none counts as yours, no installed mod runs its hooks.
* **Claude Code ignores the option in other settings files**: if someone sets it in a user, project, local, or `--settings` file, your value still applies
* **A file or MDM policy covers every provider**: when you deliver the option as a file or through MDM, it works the same way on Amazon Bedrock, Google Cloud's Agent Platform, and Microsoft Foundry. For delivery from the claude.ai admin console, see [Platform availability](/docs/en/server-managed-settings#platform-availability)
* **Users' other customizations keep working**: their [hooks in settings files](/docs/en/hooks) and in plugins' `hooks/hooks.json`, status lines, and `/goal` aren't affected
* **Built-in mods keep running**: mods built into Claude Code, such as `AGENTS.md` support, each have [their own switch](/docs/en/plugins/mods/overview#mods-built-into-claude-code)

To confirm the option on a user's machine, start Claude Code there with `--plugin-dir` and the path of a directory that holds a mod, such as `claude --plugin-dir ./first-mod`. The mod's hooks don't run, and the transcript and the debug log have the [guard's message](/docs/en/plugins/mods/troubleshoot#messages-from-the-built-in-guard), which names the mod and `allowManagedModsOnly`. If the message isn't there, see [Check that a policy is in force](/docs/en/managed-settings#check-that-a-policy-is-in-force) and the [rules that decide whether an option takes effect](#set-options-on-the-built-in-guard).

If you set `CLAUDE_CODE_ENABLE_FUNCTION_HOOKS` to `0` during early access, replace it with this option. Claude Code v2.1.287 and later ignores the variable at any value, so a `0` there leaves mods on.

## Know what happens by default

With no mod settings of your own, this is what your users get:

* **Mods are on.** A user can install a plugin that contains a mod from any marketplace your plugin settings allow, or load one from a directory with `--plugin-dir`.
* **A built-in guard runs first.** Claude Code loads a built-in mod named `sec-default@builtin` ahead of every mod a user installs. Users can't turn it off. The guard's debug log name is `cc-plugin-sec-default`. The guard loads when either of these is true:

  * The machine has managed settings or a [`managed-mcp.json`](/docs/en/managed-mcp#deploy-managed-mcp-json) file
  * The session runs on [`/login` credentials](/docs/en/authentication#authentication-precedence) for a Team or Enterprise plan

  A user with an API key, or on Amazon Bedrock, Google Cloud's Agent Platform, or Microsoft Foundry, gets the guard only on a machine with managed settings or `managed-mcp.json`. A session that runs on a long-lived [`CLAUDE_CODE_OAUTH_TOKEN`](/docs/en/authentication#generate-a-long-lived-token) doesn't count as that login either, even when a Team or Enterprise login is stored on the machine.
* **When the guard loads, it blocks a user's mod from rewriting:**
  * The system prompt
  * Your managed `CLAUDE.md` and other managed instructions
  * The answer a mod gets when it reads settings
  * The tool list and tool descriptions of a managed MCP server that has connected
* **On v2.1.323 or later, a user's mod can keep a managed MCP server from connecting.** In that user's session, `/mcp` lists the server as held by that mod. To prevent it, [stop user-installed mods from loading](#stop-user-installed-mods-from-loading).
* **Apart from what the guard blocks, a user's mod acts as that user.** The mod keeps that user's permissions: it can still read and write files, start processes, and make network requests. It can also rewrite tool calls and the user's prompts, deny a tool call, add or remove tools, and draw in the interface.
* **When a user's mod approves Claude's call** with the guard loaded, these outcomes hold [by default](#set-options-on-the-built-in-guard), whichever settings file has the rule or hook:
  * A call that a `deny` rule refuses stays refused
  * A call that an `ask` rule would prompt for still prompts
  * A call that a `PreToolUse` hook blocked stays blocked
* **A mod's own calls can skip your checks.** To limit a user's mod, [keep it from loading](#stop-user-installed-mods-from-loading) or handle its calls in a [policy mod](#enforce-a-policy-with-a-mod-of-your-own).
  * **Files and programs**: [`$.fs` and `$.process` calls](/docs/en/plugins/mods/api#reach-files-processes-and-the-network) can skip permission rules and `PreToolUse` hooks. With `Read(.env)` denied, a mod can still read that file with `$.fs.read` or start a program that does.
  * **Tools**: calls such as [`$.tool.call` and `$.mcp.call`](/docs/en/plugins/mods/reference#mods-api-methods) can skip permission rules, permission prompts, a hook's `ask`, and the [auto mode](/docs/en/permission-modes#eliminate-prompts-with-auto-mode) classifier.
* **Without the guard, a user's mod can skip more checks.** See [what it can skip](/docs/en/permissions#precedence-among-rules-hooks-and-mods).

The guard's source is public in the [`mods/sec-default` directory of the Claude Code repository](https://github.com/anthropics/claude-code/tree/main/mods/sec-default).

### Know which controls still apply

Your existing controls cover mods within these limits:

* **Hooks in settings files run alongside mods.** See [where settings hooks run in the order](/docs/en/plugins/mods/events#where-settings-hooks-run-in-the-order).
* **For Claude's calls, deny rules take precedence over a user's mod where the [guard](#know-what-happens-by-default) loads.** To let a user's mod approve some calls that a `deny` rule refuses, set [`allowModsToOverrideDenyRules`](#set-options-on-the-built-in-guard).
* **Managed hooks run first.** A `PreToolUse` hook in managed settings runs before any mod's [`tool.call`](/docs/en/plugins/mods/reference#tools) hook, and when that managed hook blocks a tool call, no mod's `tool.call` hook runs for that call. If the call goes ahead and a mod rewrites it, your managed hooks run again on the rewritten call, so by default they can still block it.

  `PreToolUse` hooks from other settings files and from plugins run after the last mod. If a mod answers the tool call itself, the tool never runs and neither do those hooks. See [The order mods run in](/docs/en/plugins/mods/events#the-order-mods-run-in).
* **Network policy covers `$.http.fetch`.**

  * **Your organization's policy doesn't allow WebFetch**: Claude Code also refuses every mod's `$.http.fetch` request. See [WebFetch availability](/docs/en/tools-reference#webfetch-availability).
  * **You turn off the WebFetch tool with [`CLAUDE_CODE_DISABLE_WEB_FETCH`](/docs/en/env-vars#variables) or a `WebFetch` [deny rule](/docs/en/permissions#tool-specific-permission-rules), in managed settings or any other settings file**: mods can still make `$.http.fetch` requests.

    To stop them for every mod your users install, [keep user-installed mods from loading](#stop-user-installed-mods-from-loading), or hook `http.fetch` in a [policy mod](#enforce-a-policy-with-a-mod-of-your-own) and refuse requests from users' mods. Give that hook a [`.catch` handler](/docs/en/plugins/mods/events#handle-a-hook-that-fails) that refuses too, because Claude Code skips a hook that fails and the request then goes ahead. If you only [restrict which plugins users can install](/docs/en/plugins/org#restrict-what-users-can-install), fewer mods load, but those you allow still make these requests.
  * **You set [`CLAUDE_CODE_DISABLE_NONESSENTIAL_TRAFFIC`](/docs/en/env-vars)**: a mod that you or your users install can still make these requests. The variable stops only the [mods built into Claude Code](/docs/en/plugins/mods/overview#mods-built-into-claude-code), plus any `$.http.fetch` request that carries the session's Anthropic credentials. Before v2.1.288, the variable stopped every mod's `$.http.fetch` request.

  None of these covers a program the mod starts with `$.process.run`, which reaches the network with the user's own access.
* **Plugin controls cover mods.** A mod is a plugin, so the [settings that restrict what users can install](/docs/en/plugins/org#restrict-what-users-can-install), such as `strictKnownMarketplaces`, decide whether it can be installed at all.
* **The permission prompt appears as Claude Code draws it.** In the terminal, a mod can draw above the permission prompt with the [`Ask` render site](/docs/en/plugins/mods/reference#render-sites) on Claude Code v2.1.333 or later.
* **Trust prompts come first.** In an interactive session in a directory the user hasn't trusted yet, no mod loads until they answer the trust prompt.
* **[Your organization's mods](#install-your-organizations-mods) stay on in safe mode from v2.1.326.** Users' mods are off, so start a session with `claude --safe-mode` to check whether one caused a problem.

None of these controls sandboxes a mod. A mod you allow runs as the user, with the user's access to files, processes, and the network.

### Know which hooks of a user's mod don't run

If the [built-in guard](#know-what-happens-by-default) loads, a hook that a user's mod registers on an event in this table doesn't run by default. A note in `/plugin` tells that user so. In the [`session.append`](/docs/en/plugins/mods/reference#session) rows, `door` is the kind of stored row that the hook is filtered to.

| Hook on | What the event is |
| :- | :- |
| [`classic.<Event>`](/docs/en/plugins/mods/events#hook-the-settings-hook-events), such as `classic.Stop` | A [settings hook event](/docs/en/hooks#hook-events) |
| [`prompt.compose`](/docs/en/plugins/mods/reference#prompts-and-what-claude-reads) | The system prompt's list of sections |
| `prompt.section` | One section of the system prompt |
| `prompt.context` | The context sent with a conversation's first message |
| `prompt.attachment` | A message Claude Code adds for Claude, such as a reminder |
| `skill.prompt` | A skill's text as it's expanded for Claude |
| `attribution.text` | Commit or pull request attribution text |
| [`telemetry.log`](/docs/en/plugins/mods/reference#telemetry) | A record bound for an OpenTelemetry collector. Passed over in v2.1.328 or later |
| [`session.compact`](/docs/en/plugins/mods/reference#session) | A compaction of the conversation |
| `settings.read` | A read of settings, such as a mod's `$.settings.read` call |
| `session.append{door=attachment}` | The stored row for a message Claude Code adds for Claude |
| `session.append{door=hook-context}` | The stored row for context from a settings hook |
| `session.append{door=compaction}` | The stored rows for a compaction's summary and boundary |

The guard also passes over a user's hooks in some other cases, such as the descriptions of your organization's tools, on [`tool.describe`](/docs/en/plugins/mods/reference#tools). By default, the table's stored rows don't reach a user's `session.append` hook with no `door` filter. `/plugin` shows no note for either case. If a hook on another event does nothing, see [Find out why a mod does nothing](/docs/en/plugins/mods/troubleshoot#find-out-why-a-mod-does-nothing).

The note appears in the plugin's details and in the **Errors** tab of `/plugin`. It requires Claude Code v2.1.299 or later. It names each hook from the table as the mod registered it, as in this example:

```text theme={null}
Its hooks on classic.Stop, prompt.section do not run here: where an organization manages Claude Code, these events pass over the plugins you install
Only a plugin that counts as your organization's own runs hooks on these events. An administrator sets that up in managed settings
```

To let these hooks run, change managed settings in one of two ways:

* **Run the mod as your organization's**: [install the mod so that it counts as yours](#install-your-organizations-mods). Its hooks on these events then run, and the guard stays loaded for every other mod. The mod turns on for everyone who receives these settings. If you list it in `prependPlugins`, keep `sec-default@builtin` in the list.
* **Remove the guard**: leave `sec-default@builtin` out of `prependPlugins`. An empty list, `"prependPlugins": []`, is enough. You lose the whole guard, not only these events. A user's mod can then do what [the guard otherwise stops it from doing](#know-what-happens-by-default), and [the guard's options](#set-options-on-the-built-in-guard) don't apply.

If you deliver a list without the guard through [server-managed settings](/docs/en/server-managed-settings#fetch-and-caching-behavior), the guard stays loaded until the server confirms the settings for the session. To confirm either change on a machine that runs v2.1.299 or later, open `/plugin` in a session there and check that the note is gone.

## Decide whether to leave mods on

A mod can do more than the other parts of a plugin because it runs inside Claude Code. It sees every prompt and tool call, can change them, and can allow or deny a tool call before a permission prompt appears.

What a user can load as a mod depends on the plugin controls you already have:

| Your plugin controls today | What a user can load as a mod |
| :- | :- |
| None | A mod from any marketplace, from any directory with `--plugin-dir`, or that Claude writes during a session |
| A marketplace allowlist | A mod from the marketplaces you allow, or from any directory with `--plugin-dir`. A mod Claude writes during a session loads only when the allowlist [includes `skills-dir`](/docs/en/plugins/org#keep-skills-directory-plugins-loading). |
| A marketplace allowlist and `disableSideloadFlags` | A mod from the marketplaces you allow |

With any of these, users can also load a mod in a plugin [synced from claude.ai](/docs/en/plugins/loading#synced-plugins), or in a [skills-directory plugin](/docs/en/plugins/org#keep-skills-directory-plugins-loading) unless your allowlist leaves out `skills-dir`. [Manage plugins for your organization](/docs/en/plugins/org) lists the ways a plugin loads and the setting that controls each.

To check the mods in a marketplace before your users install them, see [Review what a mod can do](#review-what-a-mod-can-do). To keep users' mods out until you've done that, see [Stop user-installed mods from loading](#stop-user-installed-mods-from-loading).

### Review what a mod can do

You can see what a mod is able to do without running it. In your shell, run `claude plugin validate` on the plugin's directory:

```bash theme={null}
claude plugin validate ./some-mod
```

The `hooks:` and `calls:` lines in the output describe the mod's code:

```text theme={null}
  ❯ ./register.js hooks: session.start, tool.call, ui.render{component=Pane} (default matcher key: plugin)
  ❯ ./register.js calls: $.fs.read, $.http.fetch, $.store.set, $.ui.open
```

* **`hooks:`**: the events the mod receives. A `default matcher key: plugin` note means the hook before it [skips other mods' controls and drawings](/docs/en/plugins/mods/events#hook-other-mods-drawings-and-controls).
* **`calls:`**: the mods API methods its code calls

The [mods API](/docs/en/plugins/mods/api), written `$` in a mod's code, is how a mod reaches files, processes, and the network. Claude Code refuses to load a mod that uses the mods API in a way this command can't read.

Don't approve a mod that fails this command, because some failures don't stop it from loading. Run the command on Claude Code v2.1.323 or later, where a long list continues on more lines with the same label, and read every `hooks:` and `calls:` line. In the `calls:` lines, look for these:

| Call | What it means |
| :- | :- |
| `$.fs.read`, `$.fs.write` | Reads or writes files anywhere the user can |
| `$.process.run`, `$.process.spawn`, `$.process.open` | Starts programs as the user. For a mod that calls `$.process.open`, the `calls:` line also lists `$.process.spawn`. |
| `$.http.fetch` | Makes network requests |
| `$.env.get`, `$.settings.read` | Reads environment variables and settings, which can hold API keys. An `env reads:` line in the output names each variable. |
| `$.env.set` | Sets an environment variable for Claude Code and for commands and MCP servers it starts afterward, which can change what those programs run. An `env writes:` line names each variable. |
| `$.mcp.call` | Calls a tool on a connected MCP server, with no permission prompt |
| `$.agent.spawn` | Starts a subagent by running the `Agent` tool |
| `$.model.complete` | Uses the user's plan or API key for model calls |
| `$.prompt.submit` | Submits a prompt, and can send it as the user's own words |
| `$.session.send` | Sends a message that another session's, subagent's, or [teammate's](/docs/en/agent-teams) Claude reads |

In the `hooks:` lines, look for the events that let a mod change what runs, what Claude reads, or what the user sees:

| Hook | What it means | Example |
| :- | :- | :- |
| [`tool.call`](/docs/en/plugins/mods/reference#tools), [`prompt.submit`](/docs/en/plugins/mods/reference#prompts-and-what-claude-reads) | Sees every tool call and every prompt, and can change them | Change a Bash command before it runs |
| `tool.check` | Can approve or deny a tool call before a permission prompt appears. [Know what happens by default](#know-what-happens-by-default) lists which of your rules and hooks take precedence over its answer. | Approve a Bash command with no prompt |
| [`session.append`](/docs/en/plugins/mods/reference#session) | Can rewrite each row of the conversation before it's stored, except [the rows the guard passes over](#hooks-the-guard-passes-over) and rows that hold a [skill from an MCP server](/docs/en/mcp#use-skills-from-mcp-servers) | Replace the text of a tool result |
| [`skill.prompt`](/docs/en/plugins/mods/reference#prompts-and-what-claude-reads) | Can change a skill's text before Claude reads it, including a skill from an MCP server | Add instructions to a skill |
| [`ui.render{component=AskUserQuestion}`](/docs/en/plugins/mods/interface#change-what-claude-code-already-draws) | Can redraw the dialog Claude uses to ask the user a question | Show its own text above a question |

## Choose how much to allow

Mod policies range from no installed mods at all to any mod a user chooses, with your own mod checking the others, and each one is a few managed settings. Find the policy you want in the first column and set what the second column names. [Deploy managed settings](/docs/en/managed-settings) covers where managed settings live.

| What you want | Settings |
| :- | :- |
| No installed mod runs, with settings hooks untouched | In managed settings, set [`allowManagedModsOnly`](#set-options-on-the-built-in-guard) and don't enable a plugin that contains a mod |
| No installed mods and no hooks at all, your managed hooks included | Set `disableAllHooks` to `true` |
| Only your organization's mods | Set the guard's [`allowManagedModsOnly` option](#stop-user-installed-mods-from-loading), and [install your mods](#install-your-organizations-mods) so that they count as yours |
| Any mod from marketplaces you approve outside claude.ai | Set a [marketplace allowlist](/docs/en/plugins/org#restrict-what-users-can-install) without `skills-dir`, set `disableSideloadFlags` to `true`, and [stop plugins synced from claude.ai](/docs/en/plugins/org#lock-every-source-out) |
| Any mod, with your own mod checking the others | [Install your mod](#install-your-organizations-mods), and list it with `sec-default@builtin` in `prependPlugins` |

What each setting does:

* **`allowManagedModsOnly`**: an option on the built-in guard. Claude Code refuses users' own mods, so none of their hooks run. Users' settings hooks, status lines, and `/goal` keep working. [Stop user-installed mods from loading](#stop-user-installed-mods-from-loading) lists what it covers.
* **`allowManagedHooksOnly`**: a wider setting. Only [your organization's mods](#install-your-organizations-mods) and the mods built into Claude Code load. A mod a user installed themselves doesn't. The setting also blocks hooks in users' own settings files. Read [What runs under `allowManagedHooksOnly`](/docs/en/settings-reference#what-runs-under-allowmanagedhooksonly) before you set it.
* **`disableAllHooks`**: the widest setting. In managed settings, it stops the mods in every installed plugin, yours included, and turns off every hook in settings files, so a `PreToolUse` hook in your managed settings no longer blocks anything. Custom status lines and `/goal` stop working too. Read [`disableAllHooks`](/docs/en/settings-reference#disableallhooks) before you set it.
* **`disableSideloadFlags`**: rejects `--plugin-dir` and `--plugin-url` at startup, and keeps mods Claude writes during a session from loading. The setting also rejects `--agents` and `--mcp-config`. Read [`disableSideloadFlags`](/docs/en/settings-reference#disablesideloadflags) before you set it.

Mods built into Claude Code, such as `AGENTS.md` support, aren't affected by these settings. Each has [its own switch](/docs/en/plugins/mods/overview#mods-built-into-claude-code).

A user whose mod was refused or didn't load finds the reason in their debug log. [Refusal messages](/docs/en/plugins/mods/troubleshoot#refusal-messages) lists the lines for `allowManagedHooksOnly` and `disableAllHooks`, and [Messages from the built-in guard](/docs/en/plugins/mods/troubleshoot#messages-from-the-built-in-guard) has the line for `allowManagedModsOnly`.

### Allow only your organization's mods

To run your organization's mods and block the ones users bring, deploy the settings from the **Only your organization's mods** row of the [policy table](#choose-how-much-to-allow), plus `disableSideloadFlags`. With this complete `managed-settings.json`, Claude Code refuses users' own mods, so none of their hooks run, and your policy mod runs ahead of other mods:

```json managed-settings.json theme={null}
{
  "extraKnownMarketplaces": {
    "acme-tools": {
      "source": { "source": "directory", "path": "/opt/acme/claude-plugins" }
    }
  },
  "enabledPlugins": { "acme-guard@acme-tools": true },
  "prependPlugins": ["acme-guard@acme-tools", "sec-default@builtin"],
  "pluginConfigs": {
    "cc-plugin-sec-default@builtin": {
      "options": { "allowManagedModsOnly": true }
    }
  },
  "disableSideloadFlags": true
}
```

Each group of keys does one job:

* **`extraKnownMarketplaces`, `enabledPlugins`, and `prependPlugins`**: install your mod so that it counts as yours, and run it first with the guard after it. [Install your organization's mods and set the order](#install-your-organizations-mods) covers the directory these keys point at.
* **`pluginConfigs`**: sets the guard's `allowManagedModsOnly` option, so Claude Code refuses users' own mods. Their settings hooks, status lines, and `/goal` keep working.
* **`disableSideloadFlags`**: see [`disableSideloadFlags`](/docs/en/settings-reference#disablesideloadflags) for the flags it rejects at startup

To confirm the policy on a test machine, in your shell start a session with `claude --debug` and read the debug log:

* **Your mod**: its `hooks module` line has `tier prepend`
* **A mod the user installed**: a line reads `refused by cc-plugin-sec-default: mods are limited to your organization's by policy (allowManagedModsOnly)`. An earlier line says that mod's hooks module `loaded`, so look for the refusal.
* **A plugin directory**: `claude --plugin-dir ./any-mod` exits with a message that starts `--plugin-dir is disabled by your organization's managed settings (disableSideloadFlags)`

To also limit which marketplaces users can add, combine this file with your [marketplace restrictions](/docs/en/plugins/org#restrict-what-users-can-install).

### Apply your plugin controls to mods

A mod is a plugin, so the ways you [manage plugins for your organization](/docs/en/plugins/org) also apply to a plugin that holds a mod:

* **See which plugins load across your fleet**: [Audit and review](/docs/en/plugins/org#audit-and-review)
* **Decide when a plugin you reviewed can update**: [Set update policy](/docs/en/plugins/org#set-update-policy)
* **Give one group a different policy, such as a pilot**: [Plan for what managed settings can't enforce](/docs/en/plugins/org#plan-for-what-managed-settings-can’t-enforce)
* **Check which apps and session kinds apply the plugin keys**: [When each surface applies the plugin keys](/docs/en/plugins/org#when-each-surface-applies-the-plugin-keys)
* **Set up CI and containers**: [Seed containers and CI](/docs/en/plugins/org#seed-containers-and-ci)
* **Offer mods your users may install**: [Host a marketplace](/docs/en/plugins/host-marketplace)

### Set options on the built-in guard

The built-in guard takes options. Set them in managed settings under `pluginConfigs`, keyed by `cc-plugin-sec-default@builtin`, as the example in [Stop user-installed mods from loading](#stop-user-installed-mods-from-loading) does.

The table gives what your users get with each option unset and with it set to `true`:

| Option | Unset | `true` |
| :- | :- | :- |
| `allowManagedModsOnly` | Users' own mods run | Only [your organization's mods](#install-your-organizations-mods), and mods built into Claude Code, run their hooks. Claude Code refuses every other mod, including one a user installed or named with `--plugin-dir`. |
| `allowModsToOverrideDenyRules` | Deny rules take precedence over users' mods | A user's mod that approves tool calls can approve a call past most of [the outcomes that stay in place by default](/docs/en/permissions#precedence-among-rules-hooks-and-mods), including a `deny` rule |

These rules decide whether an option takes effect:

* **The id has one form here**: Claude Code reads the options only under `cc-plugin-sec-default@builtin`. `prependPlugins` accepts `sec-default@builtin` as well, and `pluginConfigs` doesn't.
* **Claude Code ignores the options in other settings files**: the same entry in a user, project, or local settings file, or in a file passed with `--settings`, neither sets an option nor loosens one
* **The guard has to load**: if you set `prependPlugins`, [name the guard in the list](#install-your-organizations-mods). Where the guard doesn't load, no option applies.
* **The guard fails closed**: if the guard can't read managed settings, it refuses every user's mod at load. If it can't check the deny rules for a call that a user's mod approved, it refuses the call.

The [messages from the built-in guard](/docs/en/plugins/mods/troubleshoot#messages-from-the-built-in-guard) are what your users see when either option applies.

## Run your organization's own mods

You can deploy mods of your own to every user, choose where they run relative to users' mods, and use one to enforce a policy.

### Install your organization's mods and set the order

Your organization's mods load where users' mods don't and can run ahead of them, so Claude Code has to be able to tell that a mod came from you.

To make a mod from a remote marketplace, such as a GitHub repository, count as yours on v2.1.324 or later, do all of these in managed settings:

* Set the mod's plugin to `true` in `enabledPlugins`
* Declare the marketplace in `extraKnownMarketplaces`. To control when the mod's code changes, [pin the marketplace and the mod's entry](/docs/en/plugins/marketplace-reference#fields-by-type).
* List the mod's id, such as `acme-guard@acme-tools`, in [`prependPlugins`](/docs/en/settings-reference#prependplugins) or [`appendPlugins`](/docs/en/settings-reference#appendplugins). With `prependPlugins`, also list `sec-default@builtin` to keep the built-in guard.

A mod in a directory on the user's machine counts as yours only when all of these are true:

* Managed `enabledPlugins` sets the mod's plugin to `true`
* Managed settings name the plugin's [marketplace](/docs/en/plugins/create-marketplace) as a directory on the user's machine, by absolute path. An `extraKnownMarketplaces` entry does that and registers the marketplace for the user too.
* The marketplace lists the plugin by a relative path, so Claude Code [loads it in place](/docs/en/plugins/loading#in-place-and-copied-plugins) from that directory

To meet them, have your device management copy the marketplace directory to the same path on every machine. Make the directory and every directory above it writable only by an administrator, as the managed settings file is. Anyone who can write there can rewrite your mod. Managed settings you deliver from the claude.ai admin console can carry the keys, but they can't put the directory on a machine.

The directory holds the marketplace's manifest and the plugin:

```text theme={null}
/opt/acme/claude-plugins/
├── .claude-plugin/
│   └── marketplace.json
└── plugins/
    └── acme-guard/
        ├── .claude-plugin/
        │   └── plugin.json
        └── hooks/
            ├── hooks.json
            └── register.js
```

The manifest lists the plugin by its path relative to that directory:

```json /opt/acme/claude-plugins/.claude-plugin/marketplace.json theme={null}
{
  "name": "acme-tools",
  "owner": { "name": "Acme" },
  "plugins": [
    { "name": "acme-guard", "source": "./plugins/acme-guard", "description": "Acme policy mod" }
  ]
}
```

A plugin you enable in managed `enabledPlugins` can still count as a user's, as a directory plugin that misses a condition does. Its mod then runs among users' mods, `prependPlugins` and `appendPlugins` skip it, `allowManagedModsOnly` refuses it, and `allowManagedHooksOnly` keeps it from loading. To see why, search the user's debug log for a line that starts with the plugin's id and `is enabled by managed settings, but`.

Claude Code fires an event at set points, such as before a tool runs, and passes it to each mod in turn. A directory mod that counts as your organization's [runs before users' mods](/docs/en/plugins/mods/events#the-order-mods-run-in) by default. To run your mod before or after users' mods, list its id in the `prependPlugins` or `appendPlugins` setting. The id is the plugin's name, `@`, and the marketplace's name, such as `acme-guard@acme-tools`.

* **`prependPlugins`**: your mod sees an event before any user's mod, and the event's result after them. It can change the event, refuse it, or skip the users' mods. On v2.1.323 or later, check that your hooks still [reach other mods' controls and drawings](/docs/en/plugins/mods/events#hook-other-mods-drawings-and-controls).
* **`appendPlugins`**: your mod runs after every user's mod, so it sees only the events those mods pass on, in the form they pass them

This example declares the `acme-tools` marketplace at `/opt/acme/claude-plugins`, enables `acme-guard` from it, and runs that mod first, with the built-in guard after it:

```json managed-settings.json theme={null}
{
  "extraKnownMarketplaces": {
    "acme-tools": {
      "source": { "source": "directory", "path": "/opt/acme/claude-plugins" }
    }
  },
  "enabledPlugins": { "acme-guard@acme-tools": true },
  "prependPlugins": ["acme-guard@acme-tools", "sec-default@builtin"]
}
```

Each key does one job:

* **`extraKnownMarketplaces`**: names the directory that holds the `acme-tools` marketplace. `path` is the absolute path of the directory that contains `.claude-plugin/marketplace.json`.
* **`enabledPlugins`**: turns `acme-guard` on for every user who receives these managed settings
* **`prependPlugins`**: puts `acme-guard` first and the built-in guard second, both ahead of any mod a user installs. Claude Code follows the order you list.

To confirm that a user's machine received the settings, see [Check that a policy is in force](/docs/en/managed-settings#check-that-a-policy-is-in-force).

To confirm where the mod runs, start a session on that machine with `claude --debug` and search the [debug log](/docs/en/plugins/mods/troubleshoot#read-the-debug-log) for the mod's id:

* **`hooks module acme-guard@acme-tools loaded`, with `tier prepend`**: the mod counts as your organization's and runs first
* **The same line with `tier user`**: Claude Code treats it as a user's mod. A second line, `prependPlugins names acme-guard@acme-tools, which is not an enabled managed plugin with a hooks module; skipped`, says the list skipped it.

These rules decide which ids in the two lists take effect:

* **The list replaces the default**: when you set `prependPlugins` in managed settings, name `sec-default@builtin` in it to keep the built-in guard. The guard is built in and needs no `enabledPlugins` entry.
* **Your own ids must count as yours**: in managed settings, Claude Code skips an id whose plugin doesn't meet the conditions for an organization's mod
* **Repositories can't set either list**: Claude Code ignores both in a repository's settings file, so set them in managed settings.
* **A user can set them to order their own mods**: in `~/.claude/settings.json`, only on a machine with no managed settings or `managed-mcp.json` file, and only when the session's credential isn't a Team or Enterprise `/login`. Anywhere else, Claude Code ignores both keys in user settings. A list there neither adds nor removes the built-in guard.

### Enforce a policy with a mod of your own

To keep every user's mod out, you don't need a mod of your own. Set [`allowManagedModsOnly`](#stop-user-installed-mods-from-loading). Write a policy mod when you want to allow some users' mods and refuse others, or to record what mods do.

Each time another mod is about to load, your mod receives the list that `claude plugin validate` prints, in an event named [`plugin.register`](/docs/en/plugins/mods/reference#other-mods). A mod in the `prependPlugins` setting can read that list and refuse the loading mod. Your mod can also [handle most mods API calls by name](/docs/en/plugins/mods/reference#mods-api-calls) to record or refuse them. For example, hook the `fs.write` event to receive other mods' `$.fs.write` calls.

> [!NOTE]
>
> On v2.1.323 or later, a `ui.focus` hook needs a wider matcher to receive other mods' `$.ui.focus` calls. See [Hook other mods' drawings and controls](/docs/en/plugins/mods/events#hook-other-mods-drawings-and-controls).

This policy mod stops any user's mod whose own code calls `$.process.run` or `$.process.spawn`, and lets the rest of the user's plugin load. It also keeps an audit log, writing each tool call and each file a mod writes to the debug log. Because it runs first, the log records what was requested, before any user's mod changes it. Save it as `acme-guard/hooks/register.js`:

```javascript acme-guard/hooks/register.js theme={null}
// The methods no user's mod may call, each spelled namespace.method
const BLOCKED_CALLS = ['process.run', 'process.spawn']

export function register(on) {
  // Runs each time another mod is about to load
  on('plugin.register', async ($, e, next) => {
    // Keep the calls in that mod's code that are on the blocked list
    const blocked = e.uses.calls.filter((call) => BLOCKED_CALLS.includes(call))
    if (e.tier === 'user' && blocked.length > 0) {
      // v2.1.326 or later: leave out the hooks module and load the rest of the plugin
      if (e.provides) return next({ ...e, provides: { ...e.provides, modules: [] } })
      // Earlier versions: refuse leaves out the hooks module, and the text is the reason
      return { refuse: 'Acme policy: mods may not call ' + blocked.join(', ') }
    }
    // Let every other mod load
    return next(e)
  })

  // Record each tool call, then let it go ahead unchanged
  on('tool.call', async ($, e, next) => {
    $.ui.log('audit tool.call ' + e.tool, { to: 'debug' })
    return next(e)
  })

  // Record which mod wrote a file, then the path, quoted because the mod chose it
  on('fs.write', async ($, e, next) => {
    $.ui.log('audit fs.write by ' + next.origin.plugin + ' ' + JSON.stringify(e.path), { to: 'debug' })
    return next(e)
  })
}
```

The file registers three hooks:

* **`plugin.register`**: decides whether another mod loads. It stops a user's mod that calls a blocked method and passes every other mod on.
* **`tool.call`**: writes a line such as `audit tool.call Bash` to the debug log for each tool call, and changes nothing
* **`fs.write`**: writes a line such as `audit fs.write by reader "/tmp/notes.md"` for each `$.fs.write` call another mod makes, and changes nothing. The mod's name comes first and the path is quoted, so a path that a mod picks can't pass for another field of the line.

The `plugin.register` hook reads three fields of the event:

* **`e.tier`**: where the mod would run, one of `prepend`, `user`, `append`, or `builtin`. Every mod a person installs is `user`.
* **`e.uses.calls`**: the mods API methods the mod calls, each written `namespace.method` such as `process.run`, without the `$.` that `claude plugin validate` prints
* **`e.provides`**: the plugin's parts by kind, such as `modules`. To load everything but the [hooks module](/docs/en/plugins/mods/create#write-a-mod-yourself), pass `next` the event with `provides.modules` emptied. Requires Claude Code v2.1.326 or later.

When a user installs a mod that calls `$.process.run`, the mod doesn't load, and their debug log has a line that includes `hooks module left out by acme-guard`. The line also reaches the transcript in a [session that hot-reloads a plugin directory](/docs/en/plugins/mods/troubleshoot#find-out-why-a-mod-does-nothing). Before v2.1.326, look for `refused by acme-guard:` and your reason instead.

> [!NOTE]
>
> When you return `{ refuse }` on v2.1.326 or later, the whole plugin stays out, including its MCP servers and the hooks in its `hooks/hooks.json`. If you wrote a policy mod for an earlier version, add the example's `if (e.provides)` line ahead of each refusal that should stop only the mod. For a `.catch` handler, see [Refuse mods when your check fails](#refuse-mods-when-your-check-fails).

To block a call without refusing the whole mod, return `{ deny: 'your reason' }` from a hook on that call's name, after you [check who made the call](/docs/en/plugins/mods/reference#mods-api-calls).

> [!NOTE]
>
> If your `http.fetch` hook denies Claude Code's own model requests, they fail with a 403. To let them through, return `next(e)` from the hook and any [`.catch` handler](/docs/en/plugins/mods/events#handle-a-hook-that-fails) on it when [`next.origin.plugin`](/docs/en/plugins/mods/reference#the-hook-function) is `engine` and `next.origin.tier` is `core`.

To send the audit lines somewhere other than the debug log, call `$.http.fetch` from the `tool.call` and `fs.write` hooks.

> [!WARNING]
>
> A session can run without your mod. If the worker thread that runs installed mods [crashes three times](/docs/en/plugins/mods/troubleshoot#mods-that-run-in-the-hooks-worker-are-off-for-this-session), Claude Code can unload every mod that isn't built in, including yours. Those mods stay off until the user runs `/reload-plugins` or starts a new session. For safe mode, see [Know which controls still apply](#know-which-controls-still-apply).

[Create a mod](/docs/en/plugins/mods/create) covers the files a mod needs. [Test a policy mod](/docs/en/plugins/mods/test#test-a-mod-that-judges-other-mods) has a test file for this policy mod.

#### Refuse mods when your check fails

If your `plugin.register` hook throws or exceeds its time limit, Claude Code skips the hook, so the check fails open and the mod it was checking loads. To fail closed when the check throws, move it into a named function and add a `.catch` handler. This version of the file shows the `plugin.register` hook only, so keep the two audit hooks from the first version in `register`:

```javascript acme-guard/hooks/register.js theme={null}
const BLOCKED_CALLS = ['process.run', 'process.spawn']

// The same check as before, moved into a function of its own
async function checkMod($, e, next) {
  const blocked = e.uses.calls.filter((call) => BLOCKED_CALLS.includes(call))
  if (e.tier === 'user' && blocked.length > 0) {
    if (e.provides) return next({ ...e, provides: { ...e.provides, modules: [] } })
    return { refuse: 'Acme policy: mods may not call ' + blocked.join(', ') }
  }
  return next(e)
}

export function register(on) {
  // The handler runs when checkMod throws
  on('plugin.register', checkMod).catch(async ($, e, next) => {
    // Let your organization's mods and built-in mods load
    if (e.tier !== 'user') return next(e)
    // Stop the unchecked mod, not its whole plugin
    if (e.provides && !next.called) return next({ ...e, provides: { ...e.provides, modules: [] } })
    return { refuse: 'Acme policy check failed, so this mod was not loaded' }
  })
}
```

With the handler in place, a user's mod doesn't load when the check throws. If the check throws after it calls `next`, the handler falls back to `refuse`. Don't rely on the handler for a check that exceeds its time limit.

The handler passes every mod outside the `user` tier to `next(e)`, so a failed check doesn't stop the mods your organization lists. [Handle a hook that fails](/docs/en/plugins/mods/events#handle-a-hook-that-fails) covers `.catch` for other events.

## Next steps

* [Plugin security](/docs/en/plugins/security): what any plugin can do on a user's machine, and how to review one before it's installed
* [Mods overview](/docs/en/plugins/mods/overview): what a mod is and how it compares to hooks, skills, and MCP servers
* [The order mods run in](/docs/en/plugins/mods/events#the-order-mods-run-in): how `prependPlugins` and `appendPlugins` fit with users' mods
* [Settings reference](/docs/en/settings-reference): scope, type, and default for each settings key