# Use the mods API
Source: https://code.claude.com/docs/en/plugins/mods/api

Call the mods API from a Claude Code mod to add commands and tools, call a model, run work on a timer, message other sessions, and reach files and the network.

The mods API is the set of methods a mod calls to act: add commands and tools, call a model, run work between events, and reach the file system, processes, and the network. Every hook receives it as its first argument, `$`, with the methods grouped in namespaces such as `$.ui` and `$.fs`. [Events](/docs/en/plugins/mods/events) decide when a hook runs, and the mods API is what the hook calls once it does.

Build your [first mod](/docs/en/plugins/mods/create) before you start here. For every method, see the [type declarations](/docs/en/plugins/mods/reference#look-up).

## Add a command or a tool

A mod can add a command for the user to run and a tool for Claude to call. Register both in a `session.start` hook. Claude Code waits for that hook before the first prompt, so what you register is available from the first turn.

### Add a command

A command is for the user. Register it, then handle [`command.run`](/docs/en/plugins/mods/reference#commands-and-configuration) for its name. This example adds a `/standup` command that takes an optional number of days:

```javascript theme={null}
on('session.start', async ($, e, next) => {
  // Add /standup to the command list, with the description the user sees there
  await $.command.register({ name: 'standup', description: 'Summarize what changed today', argumentHint: '[days]' })
  return next(e)
})

// The matcher limits the hook to /standup, so other commands don't reach it
on('command.run', { command: 'standup' }, async ($, e) => {
  // e.args is the text typed after the command name, or an empty string
  return { text: 'Summary for the last ' + (e.args || '1') + ' day(s): ...' }
})
```

After the session starts, `/standup` appears with its description in the list you see when you type `/`. The `argumentHint` shows in the prompt after you type the command and a space, as in `/standup [days]`. When you run `/standup 3`, the second hook returns `Summary for the last 3 day(s): ...`, and the transcript shows that text after the plugin's name. The hook never calls `next`, because the command has no behavior other than yours.

The `text` you return prints in the transcript and Claude reads it, unless you [hide it from Claude](#hide-command-text-from-claude). To print nothing, as a command that only opens a [pane](/docs/en/plugins/mods/interface#pick-where-to-draw) does, return `{}`. To let the command run while Claude is working, add `immediate: true` to the registration.

Pick a name that no built-in command uses. Type `/` in a session to see them. `$.command.register` throws for a taken name, with a message such as `"/focus" refused: it is the built-in /focus`. A hook that throws is skipped, so the rest of your `session.start` hook doesn't run either. Register commands last in that hook, or wrap the call in `try` and `catch`.

#### Hide command text from Claude

To print a command's text without Claude reading it, return `{ text, isTextDisplayOnly: true }` from a hook that doesn't call [`next`](/docs/en/plugins/mods/reference#the-hook-function), and leave `immediate` off the registration. Otherwise, or before v2.1.326, Claude can read the text.

#### Set the exit code of a non-interactive run

To set the exit code when you run `claude -p "/standup"` in your shell, return an `exitCode` field from the `command.run` hook, as an integer from 0 to 255. Make the command the whole prompt, and return from the hook without calling [`next`](/docs/en/plugins/mods/reference#the-hook-function). If you pass [`--output-format stream-json`](/docs/en/cli-reference#cli-flags), Claude Code ignores the field.

### Add a tool

A tool is for Claude. Register it with a name, a description Claude reads, and a JSON Schema for its input. Claude sees it under a longer name made of `mcp__`, your plugin's name, two underscores, and the name you registered. You handle its calls in a [`tool.call`](/docs/en/plugins/mods/events#guard-or-change-a-tool-call) hook filtered to that full name. This example, from a plugin named `my-mod`, registers `ticket`, so the full name is `mcp__my-mod__ticket`. It gives Claude a tool that looks up a ticket in an issue tracker:

```javascript theme={null}
on('session.start', async ($, e, next) => {
  await $.tool.register({
    name: 'ticket',
    // Claude decides when to call the tool from this description
    description: 'Look up a ticket by its id and return its title and status',
    // The arguments Claude has to send: one required string named id
    inputSchema: { type: 'object', properties: { id: { type: 'string' } }, required: ['id'] },
  })
  return next(e)
})

// The full tool name is mcp__, the plugin's name, and the registered name
on('tool.call', { tool: 'mcp__my-mod__ticket' }, async ($, e) => {
  // The tool's arguments are fields of e, so the id is e.id
  const response = await $.http.fetch('https://tickets.example.com/api/' + encodeURIComponent(e.id))
  // Return a result either way, so Claude learns when the lookup failed
  return { result: response.ok ? response.text : 'Lookup failed with status ' + response.status }
})
```

When you ask about a ticket, Claude can call `mcp__my-mod__ticket` with its id. The second hook fetches the ticket and returns the response body, which Claude reads as the tool's result. When the server answers with an error status, Claude reads `Lookup failed with status` and the number.

> [!TIP]
>
> When [MCP tool search](/docs/en/mcp#scale-with-mcp-tool-search) defers a registered tool, Claude sees its name but not its description until it searches for it. If Claude should consider the tool on every turn, add [`isDeferred: false`](/docs/en/plugins/mods/reference#tools) to the registration to [load the full tool upfront](/docs/en/mcp#exempt-a-server-from-deferral). The field requires Claude Code v2.1.293 or later, and earlier versions ignore it.

## Call a model

A mod can send its own requests to a model for a small job such as classifying or summarizing text. `$.model.complete` sends your prompt on its own, and `$.model.fork({ prompt })` sends the current conversation with your prompt at the end.

This table compares what each request contains when you pass `$.model.complete` a text `prompt` without the [`tools` or `from` option](/docs/en/plugins/mods/create#get-the-types-for-your-build):

| In the request | `$.model.complete` | `$.model.fork` |
| :- | :- | :- |
| Model | The `model` you pass | The session's model |
| System prompt | A short [attribution block](/docs/en/llm-gateway-protocol#system-prompt-attribution-block), then your `system` if you pass one | The session's system prompt |
| Messages | One user message, your `prompt` | The conversation so far, then your `prompt` as a user message |
| CLAUDE.md and other project context | Not included | Included, as in the conversation's last request |
| Tools | None | Claude's tools, which the model can't call |

A fork repeats the conversation's last request, so the Claude API serves most of it from the [prompt cache](/docs/en/prompt-caching) while the conversation is still cached.

Both calls use the session's credentials, so they bill to the user's plan, API key, or cloud provider. [The types for your build](/docs/en/plugins/mods/create#get-the-types-for-your-build) document every `$.model` method.

### Send one prompt

Pass `model` and `prompt` to `$.model.complete`. `prompt` becomes the user message. To give the model instructions, such as a role or an output format, also pass `system`, which becomes the system prompt.

This hook answers a `/triage` command, [registered as a command](#add-a-command), by asking a small model to label the text typed after it:

```javascript theme={null}
on('command.run', { command: 'triage' }, async ($, e) => {
  const r = await $.model.complete({
    model: 'haiku',
    // The system prompt sets the job, and the prompt carries the text to label
    system: 'Reply with one word: bug, feature, or question.',
    prompt: e.args,
    // One word needs few tokens, and the call gives up after 15 seconds
    maxTokens: 20,
    timeoutMs: 15000,
  })
  // r.text exists only when the model answered, so check r.isAnswered first
  const label = r.isAnswered ? r.text.trim() : 'unknown'
  return { text: 'Label: ' + label }
})
```

When you run `/triage the export button does nothing`, the mod sends that text to the model and prints its answer, such as `Label: bug`. When the model doesn't answer, the label is `unknown`.

A Claude API failure doesn't reject the call, so check `r.isAnswered`, and read `r.reason` when it's `false`. The call rejects for a request Claude Code won't send, such as a model your organization blocks.

[The types for your build](/docs/en/plugins/mods/create#get-the-types-for-your-build) list the other options, such as `effort`, and the [limits](/docs/en/plugins/mods/reference#limits) give the `maxTokens` default.

### Use prompt caching

`$.model.complete` supports the Claude API's [prompt caching](https://platform.claude.com/docs/en/build-with-claude/prompt-caching). The API caches the start of a request, called the prefix, up to a [cache breakpoint](https://platform.claude.com/docs/en/build-with-claude/prompt-caching#explicit-cache-breakpoints) that you set. When every call starts with the same long static content, such as instructions or reference material, set a breakpoint at the end of that content. Later calls then read it from the cache instead of paying the full input price for it.

To set a breakpoint, pass `prompt` as an array of `{ text }` blocks instead of a string, and add `cache: true` to the last block of the static content. Claude Code sends that block with the API's `cache_control` field. `system` takes the same array form. To decide between them, see [Choose between `prompt` and `system`](#choose-between-prompt-and-system).

> [!NOTE]
>
> Arrays of blocks require Claude Code v2.1.292 or later. Earlier versions reject an array in `prompt` with an error that ends with `takes { model, prompt } (host check)`, and they leave an array in `system` out of the request.

This version of the [`/triage` hook](#send-one-prompt) sends a long set of labeling rules before the text to label, with a breakpoint after the rules. `RULES` is a string of your own:

```javascript theme={null}
on('command.run', { command: 'triage' }, async ($, e) => {
  const r = await $.model.complete({
    model: 'haiku',
    prompt: [
      // Identical on every call, so it forms the cached prefix
      { text: RULES, cache: true },
      // Changes on every call, so it goes after the breakpoint
      { text: e.args },
    ],
  })
  return { text: 'Label: ' + (r.isAnswered ? r.text.trim() : 'unknown') }
})
```

The TTL and the number of breakpoints have these limits:

* **TTL**: a cache entry lasts five minutes after its last use. The TTL comes from the user's Claude Code settings, not from the call. For one hour, set [`subagentPromptCacheTtl`](/docs/en/prompt-caching#choose-the-ttl-yourself) to `1h`.
* **Breakpoints per request**: the API accepts [up to four](https://platform.claude.com/docs/en/build-with-claude/prompt-caching#when-to-use-multiple-breakpoints), and one more comes back as an `api-error` in `r.reason`

#### Choose between `prompt` and `system`

Put the static content that your calls share at the start of `prompt` unless you know that your requests go directly to the Claude API:

* **Directly to the Claude API, with an API key or a Claude subscription**: either field works
* **Through [Amazon Bedrock](/docs/en/amazon-bedrock), [Claude Platform on AWS](/docs/en/claude-platform-on-aws), [Google Cloud's Agent Platform](/docs/en/google-vertex-ai), [Microsoft Foundry](/docs/en/microsoft-foundry), or an [LLM gateway](/docs/en/llm-gateway)**: use `prompt`. Claude Code begins the system prompt with an [attribution block](/docs/en/llm-gateway-protocol#system-prompt-attribution-block) whose fingerprint comes from the start of the user message. The `api.anthropic.com` endpoint strips that block before caching. Other endpoints receive it as part of the prompt, so a breakpoint in `system` can miss when `prompt` starts differently.
* **In a mod that other people run**: use `prompt`, because you don't choose their provider

`system` comes before `prompt` in the prefix, so a breakpoint in `prompt` covers `system` too, and a call with a different `system` misses the cache.

#### Check for cache hits

The result of `$.model.complete` has a `usage` object with the API's [cache fields](https://platform.claude.com/docs/en/build-with-claude/prompt-caching#tracking-cache-performance). `usage.cache_creation_input_tokens` counts the tokens the call wrote to the cache, and `usage.cache_read_input_tokens` counts the tokens it read from the cache. When caching works, the first call writes tokens and later calls within the TTL read them.

If every call writes and none reads, the prefix differs between calls or the calls are further apart than the TTL. For a prefix that differs, see [Choose between `prompt` and `system`](#choose-between-prompt-and-system).

If both fields stay at zero on calls the model answered, nothing was cached. Check for each of these causes:

* **The prefix is too short**: the API doesn't cache a prefix under the model's [minimum length](https://platform.claude.com/docs/en/build-with-claude/prompt-caching#cache-limitations), and it returns no error
* **Prompt caching is disabled**: when a [`DISABLE_PROMPT_CACHING` variable](/docs/en/prompt-caching#disable-prompt-caching) applies to the model, Claude Code removes the breakpoints and sends the text uncached
* **Your gateway strips `cache_control`**: a gateway can [remove the field and still return success](/docs/en/prompt-caching#where-the-cache-lives)
* **Another mod rewrites the start of the text**: Claude Code then [sends it without breakpoints](#what-a-model-complete-hook-receives)

### What a `model.complete` hook receives

To inspect or change other mods' requests, hook the [`model.complete`](/docs/en/plugins/mods/reference#mods-api-calls) event. For a request with a text `prompt` and no [`tools` or `from` option](/docs/en/plugins/mods/create#get-the-types-for-your-build), read the text from these fields:

* **`e.prompt`**: always a string. When the caller passed an array, it's the blocks' text concatenated in order.
* **`e.system`**: a string built the same way, or absent when the caller passed no `system`
* **`e.promptBlocks` and `e.systemBlocks`**: the caller's arrays, each present when the caller passed an array for that field

To change the text, call `next` with a copy of the event that has a new `prompt` or `system`. To keep the caller's [cache breakpoints](#use-prompt-caching), add your text at the end, as in `next({ ...e, prompt: e.prompt + NOTE })`.

## Run work in the background

Work that outlives one event, such as checking on something once a minute, runs on a timer you start from `session.start`. A hook itself runs for one event and has a [time limit](/docs/en/plugins/mods/reference#limits) on its own execution time.

`$.clock.every` and `$.clock.after` take the place of `setInterval` and `setTimeout`, with the delay in milliseconds first: `$.clock.after(5000, fn)` calls `fn` once, five seconds from now. Each returns a timer with a `cancel()` method, and `await $.clock.now()` gives the time in milliseconds.

This hook looks up a pull request's checks once a minute and shows the result under the prompt. `summarize` is a function of your own that turns the command's JSON output into a few words:

```javascript theme={null}
on('session.start', async ($, e, next) => {
  // Call the function every 60,000 milliseconds, starting one minute from now
  $.clock.every(60_000, async () => {
    const status = await $.process.run(['gh', 'pr', 'checks', '--json', 'state'])
    // Replace the line under the prompt with the latest summary
    $.ui.status('checks: ' + summarize(status.stdout))
  })
  // Return without waiting for the timer, so the session starts right away
  return next(e)
})
```

The session starts as usual. A minute later, a line appears under the prompt with a `⚠`, the mod's name, and then `checks:` and your summary. It's replaced once a minute after that. The timer's callback runs outside any event, so it keeps running between turns and doesn't start one. If the callback throws, the error goes to the [debug log](/docs/en/plugins/mods/troubleshoot#read-the-debug-log) and the timer runs again at the next interval.

### Show something without starting a turn

A background job can show the user something without starting a turn. Each of these calls puts text in a different place:

| Call | What the user sees |
| :- | :- |
| `$.ui.status(text)` | One line under the prompt that stays until you change it. It starts with `⚠` and the mod's name, as in `⚠ my-mod: checks: 3 passing`. |
| `$.ui.toast(text)` | A toast notification with the mod's name that disappears after a few seconds. It's a box at the top right in [fullscreen rendering](/docs/en/fullscreen), and one line at the right under the prompt in the classic renderer. |
| `$.ui.log(text)` | A dim line in the transcript with the mod's name, as in `my-mod: build finished`. Claude doesn't read it. |
| `$.ui.notify(text)` | A notification from their terminal, outside Claude Code, sent the way their [`preferredNotifChannel`](/docs/en/settings-reference#preferrednotifchannel) setting says. The mod's name is its title unless you pass a non-empty `{ title }`, which is shown as you give it. |

`$.ui.notify` is the only one of these that answers. It resolves to `{ isSent: true, channel }` when the user's channel wrote the notification to their terminal. `channel` is the setting's value that sent it, such as `kitty` or `terminal_bell`. The `terminal_bell` channel rings the bell and shows neither your text nor the title.

Otherwise the call resolves to `{ isSent: false, reason }`:

| `reason` | Meaning |
| :- | :- |
| `disabled` | The user set `preferredNotifChannel` to `notifications_disabled` |
| `no-channel` | The setting is `auto` and their terminal has no notification Claude Code can send |
| `no-surface` | The session has no terminal, as in a `-p` run, the Agent SDK, the desktop app, the VS Code extension, or a cloud session. Also the answer to a call made before the session starts, while your mod is loading, and to a call made while Claude Code is exiting |
| `refused` | Another mod's hook on `ui.notify` answered in Claude Code's place without sending |

The call rejects instead of resolving when `text` isn't a string, when another mod's hook on `ui.notify` returns `{ deny }`, or when writing to the terminal fails.

Your mod can't choose the channel, and Claude Code doesn't limit how often a mod notifies. The user's setting is the only switch.

When the call reaches a running session, the user's [`Notification` hooks](/docs/en/hooks#notification) run with the type `plugin_notification`. They run even when the answer is `disabled`, and in a session with no terminal, where the answer is `no-surface`. No hook runs for a call made before the session starts or while Claude Code is exiting. The hook your mod called `$.ui.notify` from is left out of that run, so a `classic.Notification` hook that notifies isn't called again for its own notification.

A terminal doesn't report whether it showed the notification, so `isSent: true` means it was sent, not that the user saw it.

This example notifies when the main conversation's turn ends without an interruption, and falls back to a toast when no notification with text went out. It doesn't wait for the notification before passing the event on, because the user's `Notification` hooks run first and can take a while:

```javascript theme={null}
on('turn.complete', ($, e, next) => {
  const isMainTurn = e.agentId === undefined && !e.isAborted
  const fallBack = () => $.ui.toast('Turn finished')
  if (isMainTurn) {
    $.ui.notify('Turn finished').then(sent => {
      const hasText = sent.isSent && sent.channel !== 'terminal_bell'
      if (!hasText) fallBack()
    }, fallBack)
  }
  return next(e)
})
```

In the [VS Code extension](/docs/en/plugins/mods/interface#draw-in-the-vs-code-extension), status lines and toasts show above the prompt box instead, and log lines in the conversation.

### Start a turn from a background job

When a background job finds something that needs Claude's attention, it can start a turn by submitting a prompt with `$.prompt.submit({ text })`. Claude reads the text after a sentence that names your mod as the sender. To send it as the user's own words, without that sentence, add `asUser: true`. The call waits until the session is idle and then starts a new turn. It resolves when that turn starts, so don't `await` it in a handler that runs while Claude is working.

### Stop background work

Timers stop after the module reloads. For long-running work inside a hook, `next.signal` is an `AbortSignal` that aborts when the event your hook is handling is abandoned, for example when the user interrupts. Pass it to anything long-running.

### Calls and background work after the user interrupts a turn

The reason `the session was stopped and nobody has sent input since` in a result or error means the user stopped a running turn, such as with Esc or **Stop**. After that interruption, calls that start new work in the session are refused until the user's next input, such as a message at the prompt.

Apart from `$.prompt.submit` and `$.command.run`, this handling of calls and background work after an interruption requires Claude Code v2.1.304 or later.

#### Retry a refused or dropped call

Make a refused or dropped call again from a [`turn.complete`](/docs/en/plugins/mods/events#follow-a-turn) hook. Calls stay refused until the user's next input, and nothing queues or repeats them for you.

When a call's result or error contains one of these strings, keep its arguments for a later retry:

* **`the session was stopped and nobody has sent input since`**: the call was refused
* **`was removed from the queue before it ran`**: the prompt or command left the queue without running and was dropped, for example when the user stopped the turn

In this example, call `submitPrompt` from your background job in place of [`$.prompt.submit`](#start-a-turn-from-a-background-job). Put the `pendingText` variable and the `submitPrompt` function above [`register`](/docs/en/plugins/mods/reference#files), and the `turn.complete` hook inside it, because [validation](/docs/en/plugins/mods/create#check-what-claude-code-reads-from-your-mod) refuses `$` passed to a function declared inside `register`. When the result or the error carries one of those strings, `submitPrompt` keeps the text in `pendingText` for the `turn.complete` hook to submit again:

```javascript theme={null}
// The text of the last refused or dropped prompt, or null
let pendingText = null

async function submitPrompt($, text) {
  let reason
  try {
    const result = await $.prompt.submit({ text })
    reason = result?.drop ?? ''
  } catch (error) {
    reason = String(error?.message ?? error)
  }
  if (reason.includes('the session was stopped and nobody has sent input since') ||
      reason.includes('was removed from the queue before it ran')) {
    pendingText = text
  }
  // Any other result or error isn't retried
}

on('turn.complete', async ($, e, next) => {
  if (pendingText !== null) {
    const text = pendingText
    // Empty pendingText before retrying, so that a second run of this hook
    // doesn't submit the same text.
    pendingText = null
    // Not awaited: the hook would stay open until the new turn starts
    submitPrompt($, text)
  }
  return next(e)
})
```

Before the user's next input, `turn.complete` can fire for the interrupted turn itself and for a subagent's turn, and calls made then are refused again. In that case `submitPrompt` keeps the text for a later `turn.complete`.

For a call that rejects, such as `$.command.run`, catch the error and test its message the way `submitPrompt` tests `reason`.

#### What refused calls return

In the results, `<reason>` stands for the reason the call was refused. After an interruption, that's `the session was stopped and nobody has sent input since`. For other reasons, see [Calls refused in `claude -p` runs and Agent SDK sessions](#calls-refused-in-non-interactive-runs).

| Some refused calls | Result |
| :- | :- |
| `$.prompt.submit` | Resolves with `{ drop: '<reason>' }` and queues no prompt |
| `$.command.run` | Rejects with an error whose message ends with `<reason>` |
| [`$.agent.spawn`](/docs/en/plugins/mods/reference#mods-api-methods) | Resolves with `{ deny: '<reason>' }` and starts no subagent |
| `$.session.send` to a subagent that finished | Resolves with `{ isDelivered: false, reason: 'Agent "<id>" was not resumed: <reason>.' }`, where `<id>` is the subagent's id. A subagent that's still running receives the message. |
| `$.session.send` to an [agent team](/docs/en/agent-teams) teammate | Resolves with `{ isDelivered: false, reason: 'Teammate "<name>" was not messaged: <reason>.' }`, where `<name>` is the teammate's name |
| [`$.tool.call`](/docs/en/plugins/mods/reference#mods-api-methods) of Bash with `run_in_background: true`, Monitor, or CronCreate | Resolves with `{ deny: '<tool> was not run: it starts background work, a schedule or a goal, and <reason>' }`, where `<tool>` is the tool's name |

When one of these `$.session.send` or `$.tool.call` calls is refused after an interruption in an interactive session, the user can see the [`type a message to continue` toast](/docs/en/plugins/mods/troubleshoot#stopped-type-a-message-to-continue).

#### Work your mod started before the interruption

After the user stops a running turn, for example with Esc, some work your mod had already started is dropped and some waits for the user's next input.

| Work | What happens until the user's next input | What to do |
| :- | :- | :- |
| A prompt from `$.prompt.submit` still in the queue | Dropped. The call resolves with `{ drop: 'the prompt was removed from the queue before it ran' }`. | Submit it again as [Retry a refused or dropped call](#retry-a-refused-or-dropped-call) shows |
| A command from `$.command.run` still in the queue | Dropped. The call rejects with an error whose message includes `the command was removed from the queue before it ran`. | Run it again as [Retry a refused or dropped call](#retry-a-refused-or-dropped-call) shows |
| A one-time job scheduled with a tool such as CronCreate that comes due before the user's next input | Starts no turn then, and runs after that input | Nothing needed |
| A recurring job scheduled with a tool such as CronCreate that comes due before the user's next input | Starts no turn then. The job loses that run and keeps its schedule. | Nothing needed |
| An event from a monitor your mod started | The monitor keeps running, and Claude Code drops the events the monitor raises while running. | Nothing can be done |
| A subagent your mod spawned and later resumed with `$.session.send` that finishes before the user's next input | Its finish notice waits, and reaches the conversation after that input | Nothing needed |
| A foreground Bash or PowerShell command from `$.tool.call` that was already running when the user stopped the turn and reaches its timeout before their next input | Stopped at its timeout instead of [moving to the background](/docs/en/tools-reference#foreground-commands-that-move-to-the-background). The call resolves with `isError` set, and the output includes the line `Ended instead of moving to the background: plugins' input is held, by a Stop or by the host's limits.` | Run it again after the user's next input, as [Retry a refused or dropped call](#retry-a-refused-or-dropped-call) shows |

### Calls refused in `claude -p` runs and Agent SDK sessions

In a `claude -p` run or an [Agent SDK](/docs/en/agent-sdk/overview) session, a result such as `{ drop: 'the run reached its --max-turns limit' }` means the run refused your mod's call.

A refused `$.prompt.submit` resolves with `{ drop: '<reason>' }`. Other refused calls, such as `$.command.run` and `$.agent.spawn`, give the results shown in [What refused calls return](#what-refused-calls-return) with the reason in place of `<reason>`. Find your `<reason>` below for what to do about it:

* **`the run reached its --max-turns limit`**: turns from your mod's prompts and from subagents it spawns count toward [`--max-turns`](/docs/en/cli-reference#cli-flags) or the Agent SDK's [turn limit](/docs/en/agent-sdk/configuration#limit-turns-and-spend). For more turns, start the run with a higher limit. If you can't, have your mod stop making the refused call. If the run takes another prompt from the user or the SDK application, the turn count resets and the run accepts calls again.
* **`the run is past its --max-budget-usd limit`**: start the run with a higher `--max-budget-usd`, or raise the Agent SDK's [spend limit](/docs/en/agent-sdk/configuration#limit-turns-and-spend). If you can't, have your mod stop making the refused call. The limit applies to the run's total cost so far. That total keeps adding up when the run takes another prompt, so a retry returns the same reason.
* **`the host has ended its input`**: for example, the SDK application ended its [streaming input](/docs/en/agent-sdk/streaming-vs-single-mode), or stdin closed on a run started with [`--input-format stream-json`](/docs/en/cli-reference#cli-flags). The run is ending and takes no more input, so a retry returns the same reason. Have your mod stop making the refused call. If you start the run yourself, next time keep that input open until your mod has no more calls to make.
* **`the session was stopped and nobody has sent input since`**: the run was [interrupted](#calls-and-background-work-after-the-user-interrupts-a-turn), for example with the Agent SDK's [`interrupt()`](/docs/en/agent-sdk/typescript#query-object). To make the call again after the next message from the user or the SDK application, follow [Retry a refused or dropped call](#retry-a-refused-or-dropped-call).

### A `claude -p` run with your mod never exits

If your mod submits a prompt at the end of every turn, each prompt starts another turn. Without [`--max-turns`](/docs/en/cli-reference#cli-flags) or `--max-budget-usd`, a `claude -p` run that loads the mod goes on until you stop it yourself.

To make the run end on its own, add either flag to the command in your shell. If other people start the run, have your mod stop submitting prompts once its work is done. This command adds `--max-turns`:

```bash theme={null}
claude -p "find the TODOs" --max-turns 5
```

Once the run reaches that limit, the mod's next prompt is [refused](#calls-refused-in-non-interactive-runs) instead of starting a turn, and the run ends.

If the run still goes past the limit, run `claude --version` in your shell, and [update Claude Code](/docs/en/setup#update-claude-code) if yours is earlier than v2.1.304. The mod's prompts are refused at the limit from v2.1.299. If your mod spawns subagents, their turns count toward `--max-turns` from v2.1.304.

## Send and receive messages between sessions

A mod can send a plain-text message to another of your sessions, to one of this session's subagents, or to a teammate in its [agent team](/docs/en/agent-teams). It can also observe the messages that arrive and leave.

To send one, call `$.session.send({ to, text })`, which makes the same delivery the SendMessage tool makes. Set `to` by who receives the message:

* **Another of your sessions**: `{ sessionId }`
* **A subagent or teammate**: `{ agentId }`, with an id from `$.agent.list()`
* **The sender of a message you received**: the string address that message came from

The call resolves once the message is queued, with `{ isDelivered: true }`. When nothing was delivered, it resolves with `{ isDelivered: false, reason }`, and `reason` says why.

This hook answers a `/ping` command, [registered as a command](#add-a-command), by asking the session whose id you type after it for a status:

```javascript theme={null}
on('command.run', { command: 'ping' }, async ($, e) => {
  // e.args is the session id typed after /ping
  const sent = await $.session.send({ to: { sessionId: e.args }, text: 'Status? One line.' })
  // The call resolves either way, so check isDelivered to learn what happened
  if (!sent.isDelivered) $.ui.toast('Not delivered: ' + sent.reason)
  // An empty result prints nothing in this session's transcript
  return {}
})
```

When the message is queued, nothing appears in your session, and the other session's Claude reads `Status? One line.` When nothing was delivered, a toast notification gives the reason.

`session.receive` and `session.send` let a mod observe the messages. Return `next(e)` from both to pass each message through unchanged:

| Event | Fires when | Useful fields |
| :- | :- | :- |
| `session.receive` | A message arrives for this session, before Claude reads it | `e.text`, and `e.origin.kind`, such as `peer` or `peer-send-message` for another session or agent, `task-notification`, or `scheduled-trigger`. Return `{ consumed: reason }` to keep it from Claude. |
| `session.send` | A message is about to leave, from the SendMessage tool or a mod | `e.to`, `e.text`, and `e.origin.kind`, which is `model` or `plugin` |

The `session.receive` event doesn't fire for a message that the session's [inbound controls](/docs/en/cross-session-messaging#control-inbound-messages) refuse on arrival. A message that's held for your approval reaches the hook first, so a mod can read a message you haven't approved yet. The hook's `next(e)` rejects when the message isn't delivered.

The sender's name on a received message is whatever the sender wrote, so don't base a decision on it.

## Reach files, processes, and the network

A mod reaches the file system, processes, and the network through the mods API, with the same permissions as the user running Claude Code. The hooks module itself has no Node.js APIs, no timer globals such as `setTimeout`, and no network or file access of its own. Standard JavaScript and web APIs such as `URL`, `TextEncoder`, `AbortController`, and `crypto.subtle` are available. Each namespace below covers one kind of access:

| Namespace | What it does |
| :- | :- |
| `$.fs` | `read(path)`, `write(path, text)`, `exists(path)`, `stat(path)`, and `list(path)` work on files and directories |
| `$.process` | `run(['git', 'status'])` starts a command and resolves when it exits. `spawn` streams a long-running command's output. `open({ argv: ['cat'] })` starts a process you can write to and read from. It resolves with a `token` field that you pass to `send`, `read`, `signal`, `end`, and `close`, as in `read({ token })`. `open` requires Claude Code v2.1.336 or later. |
| `$.http` | `fetch(url, init)` over `http` or `https`. It resolves to `{ status, ok, headers, text }` once the body is read. |
| `$.store` | A JSON key-value store of your plugin's own, kept between local sessions on the same machine. For how long values last, locally and in Anthropic-hosted cloud sessions, see [Keep state](/docs/en/plugins/mods/interface#keep-state). |
| `$.env` | `get` and `set` environment variables. Write the name as a string literal. |
| `$.settings` | `read()` resolves to all settings, merged into one object. With `{ source }` or `{ key }`, it resolves to [one source's settings or one key's value](#read-one-source-or-one-key) instead. |
| `$.session` | `messages()` returns the transcript as a list of `{ role, text, toolUses }`. Also the working directory, model, and more. [`usage()`](/docs/en/plugins/mods/reference#mods-api-methods) returns context window use and plan limits. |
| `$.mcp` | `call` a tool on a connected MCP server |
| `$.wasm` | `compile('./engine.wasm')` turns a file of up to 64 MiB into a module you pass to `WebAssembly.instantiate`. Write the path as a string literal, relative to the calling file. Requires Claude Code v2.1.326 or later. |

Files, processes, and requests have a few rules of their own:

* **Paths**: in `$.fs` and `$.process`, a relative path resolves against the working directory of the session, or of the subagent whose event the hook is handling
* **`$.fs.list`**: returns one directory's entries as `{ name, kind, size, isLink, mtimeMs }` and isn't recursive. The `mtimeMs` field is a file's modification time in milliseconds since the epoch, or `0` for any other kind of entry.
* **`$.process.run`**: takes an argument list and uses no shell. It resolves to `{ exitCode, stdout, stderr }` whatever the exit code. It rejects if the program can't start or is still running at the timeout, which is 30 seconds by default, so wrap it in `try` and `catch`.
* **`$.http.fetch`**: follows up to five redirects. On a redirect to a different origin, it keeps only the `accept`, `accept-language`, `content-type`, and `user-agent` request headers you set and drops the rest, so a request that depends on another header, such as `Authorization`, can fail after that redirect. The [limits](/docs/en/plugins/mods/reference#limits) give its timeout and body sizes.

File, process, network, and most other mods API calls are also [events](/docs/en/plugins/mods/reference#mods-api-calls), such as `fs.read` for `$.fs.read`. A mod [earlier in the chain](/docs/en/plugins/mods/events#the-order-mods-run-in) can observe, rewrite, or refuse those calls.

A mod can refuse your `$.process.spawn` call after the command has produced output or exited, and nothing the command did is undone. The call then rejects with a message that ends with one of these strings and the refusing mod's reason:

* **`$.process.spawn started, and a plugin withheld its result:`**: the refusing mod hadn't read the command's output to the end. Claude Code stops the command if it's still running.
* **`$.process.spawn ran, and a plugin withheld its result:`**: the refusing mod had read the command's output to the end, so the command had exited

### Read all settings, one source, or one key

`$.settings.read()` resolves to one object that holds the settings from all sources in use, merged by [precedence](/docs/en/settings#settings-precedence). Pass `{ source }` to read one source instead, `{ key }` to read one key, or both:

| Call | Resolves to |
| :- | :- |
| `$.settings.read()` | The merged settings as one object. Its top-level keys are those of a `settings.json` file, such as `permissions` and `hooks`. |
| `$.settings.read({ source: 'policy' })` | That one source's settings as one object, or `{}` when that source holds no settings |
| `$.settings.read({ key: 'spinnerTipsEnabled' })` | That key's value in the merged settings, or `undefined` when the key isn't set |
| `$.settings.read({ key: 'spinnerTipsEnabled', source: 'user' })` | That key's value in that one source, or `undefined` when that source doesn't set it |

For `source`, pass the name of the one settings source to read:

* **`user`**: `~/.claude/settings.json`
* **`project`**: `.claude/settings.json`
* **`local`**: `.claude/settings.local.json`
* **`flag`**: what you pass with `--settings`, and the SDK's inline settings
* **`policy`**: [managed settings](/docs/en/managed-settings#how-claude-code-combines-managed-sources)

For `key`, pass the exact name of one top-level key, not a dotted path into a nested object. The `key` argument requires Claude Code v2.1.304 or later.

## Next steps

* [React to events](/docs/en/plugins/mods/events): hook tool calls, prompts, and turns
* [Draw in the interface](/docs/en/plugins/mods/interface): show what your mod collects in a pane or above the prompt
* [Test a mod](/docs/en/plugins/mods/test): stub any of these calls in a test
* [Mods reference](/docs/en/plugins/mods/reference): where to look up a method, and the limits