# Create a mod
Source: https://code.claude.com/docs/en/plugins/mods/create

Have Claude write a Claude Code mod from a description, or write one yourself that counts tool calls and adds a command. Learn the reload and validate loop.

A mod is a Claude Code [plugin](/docs/en/plugins/overview) with an entry file, called the hooks module: a JavaScript or TypeScript file whose functions Claude Code calls when events happen. To make one:

* **Ask Claude to write it**: [describe what you want](#ask-claude-for-a-mod) in a Claude Code session
* **Write it yourself**: [follow the tutorial](#write-a-mod-yourself) to learn how a mod's code works. You don't need Node.js, a bundler, or a build step, because Claude Code loads `.js` and `.ts` files directly.

If you haven't decided whether a mod is the right tool, read the [comparison on the overview](/docs/en/plugins/mods/overview#compare-mods-settings-hooks-skills-and-mcp-servers) first.

> [!NOTE]
>
> Use Claude Code v2.1.287 or later. In your shell, run `claude --version` to check. To see whether mods can load for you, see [Check whether mods can load](/docs/en/plugins/mods/troubleshoot#check-whether-mods-can-load).

## Ask Claude for a mod

Describe the mod you want in an interactive Claude Code session, and Claude writes it using the built-in `plugin-authoring` [skill](/docs/en/skills). Claude can load the skill when you ask for a mod, or you can load it yourself by running `/plugin-authoring` at the Claude Code prompt.

In `auto` and `bypassPermissions` [permission modes](/docs/en/permission-modes), Claude Code [can load the mod without asking you](#sessions-that-skip-the-approval). To be asked first, start a new session in `default` or `acceptEdits` mode, or [switch](/docs/en/permission-modes#switch-permission-modes) to either mode before you ask for the session's first mod. In [some sessions](#sessions-that-cant-load), the mod can't load.

**1. Describe the mod**

Ask for the mod in your own words, for example `make a mod that shows the current git branch above the prompt`.

Claude writes the mod in a directory of its own in the session's mods folder, which is `~/.claude/dev-mods/` followed by the session's ID. A mod's full path looks like `~/.claude/dev-mods/3f2a9c1e-5b7d-4e8a-9c21-6d0f4b8a7e13/git-branch/`.

**2. Approve the mod's files**

In `default` and `acceptEdits` modes, approve each of the mod's files before Claude creates it. Claude Code asks because the mods folder is a [protected path](/docs/en/permission-modes#protected-paths).

**3. Turn on the mod**

If Claude Code asks whether to turn on the mods Claude writes in this session, choose an answer:

* **Turn them on**: enables hot reloading. The mods load when the turn ends, and reload after each turn that changes their code. Your answer lasts for the session, including after you resume it.
* **Not now**: the mods [load without asking the next time that session starts](#sessions-that-skip-the-approval)

**4. Check that the mod loaded**

Run `/plugin` at the Claude Code prompt and press Tab until the **Installed** tab is selected. It lists the mod, and you can turn it off there.

**5. Try the mod**

If you asked for the git branch mod in the first step, look for the current branch name above the prompt box. To adjust the mod, tell Claude what to change.

If a transcript line that starts with the mod's name says the [change didn't load](/docs/en/plugins/mods/troubleshoot#this-mods-change-didnt-load), ask Claude for a fix. Paste that line into your message so that Claude sees it.

### Use the mod in other sessions

A mod Claude wrote loads only in the session that made it, and Claude Code deletes that session's mods folder once it's older than [`cleanupPeriodDays`](/docs/en/settings-reference#cleanupperioddays). To keep the mod, copy its directory out of the mods folder to a place of your own, such as `~/mods/git-branch`. Then choose how to load it:

* **In a session you start**: in your shell, run `claude --plugin-dir ~/mods/git-branch`
* **For other people**: [add it to a marketplace](#share-your-mod) so they can install it

### Sessions that load a mod without asking

Claude Code can enable hot reloading without asking in `auto` and `bypassPermissions` modes, and the mods load when the turn ends.

When you resume a session, interactively or with `claude -p`, the mods already in its mods folder [can load](#sessions-that-cant-load) without asking. To keep a mod from loading when you resume, delete its directory.

### Sessions where a mod Claude writes can't load

A mod Claude writes doesn't load in these cases, and Claude Code doesn't ask to load it:

* **Nobody is there to approve**: the session is in [`dontAsk` mode](/docs/en/permission-modes#allow-only-pre-approved-tools-with-dontask-mode), or it's the `claude -p` run that writes the mod, in a mode that asks first
* **An interactive session where the workspace isn't trusted**: you haven't accepted the trust prompt for the directory
* **Mods are disabled**: you started with `--safe-mode` or `--bare`, you set `disableAllHooks`, or your organization's [managed settings block it](/docs/en/plugins/mods/admin#choose-how-much-to-allow)

## Write a mod yourself

In this tutorial you build a mod named `first-mod` that counts the tool calls Claude makes, shows the count beside the spinner while Claude works, and adds a `/tally` command that prints it. You then read the type declarations Claude Code writes beside your mod and run `claude plugin validate`. Together they show you the events and methods your version offers and what Claude Code reads from your code.

This recording shows the finished mod. The spinner counts tool calls, `/tally` prints the count, and an edit to the code takes effect while the session runs:

<video aria-label="In a Claude Code session, the prompt 'list the files here and read the README' is typed and sent. The spinner reads 'Thinking · tool calls: 1' and the count rises as Claude works. The /tally command prints 'first-mod: Claude has made 3 tool calls since this mod loaded'. A line says first-mod reloaded and lists its four hooks. On the next prompt the spinner reads 'Thinking · tools used: 1'." />

You write three files:

```text theme={null}
first-mod/
├── .claude-plugin/
│   └── plugin.json
└── hooks/
    ├── hooks.json
    └── register.js
```

* **`plugin.json`**: the plugin's [manifest](/docs/en/plugins/manifest-reference)
* **`hooks.json`**: [points to your code file](/docs/en/plugins/mods/reference#files)
* **`register.js`**: your code, called the hooks module

**1. Create the plugin directory**

Create the two directories that hold the files:

> [tab] Bash or Zsh
>
> ```bash theme={null}
> mkdir -p first-mod/.claude-plugin first-mod/hooks
> ```

> [tab] PowerShell
>
> ```powershell theme={null}
> New-Item -ItemType Directory -Force first-mod\.claude-plugin, first-mod\hooks
> ```

**2. Write the manifest**

A mod is a plugin, and a mod needs a [manifest](/docs/en/plugins/manifest-reference). This mod's manifest has no special fields. Save this as `first-mod/.claude-plugin/plugin.json`:

```json first-mod/.claude-plugin/plugin.json theme={null}
{
  "name": "first-mod",
  "version": "0.1.0",
  "description": "Counts Claude's tool calls, shows the count beside the spinner, and adds a /tally command",
  "author": { "name": "Your Name" }
}
```

**3. Tell Claude Code where your code is**

When Claude Code loads a plugin, it reads the plugin's `hooks/hooks.json`. The `modules` key in that file gives the path to your code, and having it is what makes the plugin a mod. List one path, relative to `hooks.json`. Here it points to `register.js`, which you write in the next step.

Save this as `first-mod/hooks/hooks.json`:

```json first-mod/hooks/hooks.json theme={null}
{
  "description": "The first-mod hooks module",
  "modules": ["./register.js"]
}
```

**4. Write the code**

This file is the mod's code, called the hooks module. When the mod loads, Claude Code calls the `register` function the file exports and passes it a function named [`on`](/docs/en/plugins/mods/events#how-a-hook-handles-an-event). Each call to `on` registers an event handler, called a hook, for the event it names.

Save this as `first-mod/hooks/register.js`:

```javascript first-mod/hooks/register.js theme={null}
// The count, shared by the hooks below
let calls = 0

// Claude Code calls this once when the mod loads
export function register(on) {
  // Runs when the session starts, before your first prompt
  on('session.start', async ($, e, next) => {
    // Add the /tally command
    await $.command.register({
      name: 'tally',
      description: 'Show how many tool calls Claude has made',
    })
    // Let the session start as usual
    return next(e)
  })

  // Runs each time Claude is about to use a tool
  on('tool.call', async ($, e, next) => {
    calls += 1
    // Ask Claude Code to draw the interface again, so the new count shows
    $.ui.invalidate('ui.render')
    // Let the tool run as usual
    return next(e)
  })

  // Runs when you type /tally, and only then, because of the matcher
  on('command.run', { command: 'tally' }, async () => {
    // The text to print in the transcript
    return { text: 'Claude has made ' + calls + ' tool calls since this mod loaded' }
  })

  // Runs each time Claude Code draws the spinner
  on('ui.render', { component: 'Spinner' }, async ($, e, next) => {
    // Keep Claude Code's spinner, with the count added after its word
    return next({ ...e, props: { ...e.props, suffix: ' · tool calls: ' + calls + '…' } })
  })
}
```

The file keeps a count in `calls` and registers four hooks:

* **[`session.start`](/docs/en/plugins/mods/api#add-a-command-or-a-tool)** runs when the session starts, before your first prompt, and again each time the mod reloads. It adds the `/tally` command to Claude Code.
* **[`tool.call`](/docs/en/plugins/mods/events#guard-or-change-a-tool-call)** runs each time Claude is about to use a tool. It adds one to `calls` and asks Claude Code to draw the interface again.
* **[`command.run`](/docs/en/plugins/mods/api#add-a-command)** runs when you type `/tally`. It returns the text to print.
* **[`ui.render`](/docs/en/plugins/mods/interface#pick-where-to-draw)** runs each time Claude Code draws the spinner. It adds the count after the spinner's word.

[How the example mod works](#how-the-example-mod-works) explains the three arguments each hook takes and what each one returns.

**5. Load the mod**

Start Claude Code with the `--plugin-dir` flag, which loads a plugin directory for one session without installing it:

```bash theme={null}
claude --plugin-dir ./first-mod
```

**6. Try the mod**

Ask Claude to do something that takes a few tool calls, such as `list the files here and read the README`. While Claude works, the spinner's word is followed by a count that rises, as in `Thinking · tool calls: 2…`. When Claude finishes, type `/tally` and press Enter. The transcript shows `first-mod: Claude has made 2 tool calls since this mod loaded`, with your own count. Claude Code puts the plugin's name in front of the command's text.

To check the command without an interactive session, run it in non-interactive mode:

```bash theme={null}
claude -p "/tally" --plugin-dir ./first-mod
```

```text theme={null}
first-mod: Claude has made 0 tool calls since this mod loaded
```

If `/tally` isn't in the command list, the module didn't load. See [Find out why a mod does nothing](/docs/en/plugins/mods/troubleshoot#find-out-why-a-mod-does-nothing).

**7. Change the code while the session runs**

Leave the session open. In `register.js`, change `' · tool calls: '` to `' · tools used: '` in the `ui.render` hook and save. The highlighted line is the one that changes:

```javascript first-mod/hooks/register.js {4} theme={null}
  // Runs each time Claude Code draws the spinner
  on('ui.render', { component: 'Spinner' }, async ($, e, next) => {
    // Keep Claude Code's spinner, with the count added after its word
    return next({ ...e, props: { ...e.props, suffix: ' · tools used: ' + calls + '…' } })
  })
```

A line in the transcript says `first-mod` reloaded and lists its hooks, and the next spinner uses the new text, as in `Thinking · tools used: 1…`.

### How the example mod works

Each function you pass to `on` is a hook, which is an event handler. Claude Code passes every hook the same three arguments:

* **The mods API**, named `$`: every method a mod can call to reach outside itself, in [namespaces](/docs/en/plugins/mods/api) such as `$.ui` and `$.command`
* **The event**, named `e`: the [event's input](/docs/en/plugins/mods/events#how-a-hook-handles-an-event) as plain data, such as a tool call's name and arguments
* **The next handler**, named [`next`](/docs/en/plugins/mods/events#how-a-hook-handles-an-event): a function that passes the event on to the other mods and then to Claude Code's own behavior, and returns the result

The hooks in `first-mod` handle their events in these ways:

* **Observe**: the `session.start` and `tool.call` hooks return `next(e)`, so the session starts and the tool runs as usual
* **Answer**: the `command.run` hook returns its own result and never calls `next`. The second argument to `on`, `{ command: 'tally' }`, is a filter, called a [matcher](/docs/en/plugins/mods/events#filter-which-events-a-hook-handles), so the hook runs only for `/tally`.
* **Rewrite**: the `ui.render` hook calls `next` with a copy of `e` whose `suffix` holds the count, so Claude Code draws its usual spinner with your text after the word

When you change the hooks module's code during an interactive `--plugin-dir` session, Claude Code hot-reloads the module. Each reload runs `register` again, so `calls` resets to `0` and `/tally` starts counting again. To keep a value across reloads, see [Keep state](/docs/en/plugins/mods/interface#keep-state).

## Keep working on a mod

Once a mod loads, you can have Claude change it, check your code against the type definitions for your version, list the events and calls Claude Code finds in it, and test it.

### Change a mod with Claude

To change a mod you already have, start the session with `--plugin-dir` pointed at the mod's directory, so that what Claude writes loads in the same session:

```bash theme={null}
claude --plugin-dir ./first-mod
```

Then ask for the change, for example `add a /tally-reset command to this mod that sets the tally back to zero`. Claude edits the hooks module, runs `claude plugin validate`, and fixes what it reports.

A directory you load with `--plugin-dir` is a [protected path](/docs/en/permission-modes#protected-paths), so in `default` and `acceptEdits` modes you're asked to approve each of Claude's edits to the mod.

The mod reloads when Claude's turn ends, so you can try `/tally-reset` as soon as Claude finishes.

### Get type definitions for your version

When Claude Code loads a mod from `--plugin-dir` in an interactive session, or a mod [Claude wrote for you](#ask-claude-for-a-mod), it writes TypeScript declaration files into the mod's `.claude-plugin/types/` directory. They describe the exact events, mods API methods, and elements in the Claude Code version you're running, so your editor can autocomplete and type-check your hooks. The directory holds these files:

| Path | What it declares |
| :- | :- |
| `claude-code/index.d.ts` | Every event and its input and result, every mods API namespace and method, and the elements each surface can draw |
| `claude-code-tools/index.d.ts` | The built-in tools' inputs and results, so that checking `e.tool === 'Bash'` narrows `e` |
| `claude-code-mcp/index.d.ts` | The inputs of the session's MCP tools, updated when the mod hot-reloads with a server connected |
| `index.d.ts` in a directory named for a plugin | What that plugin adds to the mods API. There's one directory for each plugin your `plugin.json` lists under `dependencies`. |
| `tsconfig.json` | Compiler options that fit a hooks module |

If your mod has no `tsconfig.json` of its own, Claude Code adds one at the mod's root that extends the generated one, so your editor and `tsc -p ./first-mod` type-check the mod without more setup.

To look up an event or method, [search `claude-code/index.d.ts`](/docs/en/plugins/mods/reference#look-up) for its name, such as `'tool.call'`.

### Check what Claude Code reads from your mod

To see your mod the way Claude Code sees it, without running your code or starting a session, use `claude plugin validate`. It checks the manifest and runs the same static analysis on the hooks module's source that Claude Code runs when it loads a mod. In your shell, run it on the mod's directory:

```bash theme={null}
claude plugin validate ./first-mod
```

For `first-mod`, the output includes these lines.

```text theme={null}
  ❯ ./register.js hooks: session.start, tool.call, command.run{command=tally}, ui.render{component=Spinner}
  ❯ ./register.js calls: $.command.register, $.ui.invalidate

✔ Validation passed
```

The following table describes lines the output can include.

| Line | What it lists |
| :- | :- |
| `hooks:` | The events your module hooks, each with its filter in braces |
| `calls:` | The mods API methods your module calls |
| `env reads:`, `env writes:` | The environment variables your module reads or sets with `$.env` |
| `state reads:`, `state writes:` | The [`$.state`](/docs/en/plugins/mods/interface#keep-state) values your module reads or writes |
| `gating hook` | A hook that can refuse an action and whether it has a [`.catch` handler](/docs/en/plugins/mods/events#handle-a-hook-that-fails), as in `gating hook without .catch: tool.call` |

If an event you meant to handle is missing from the `hooks:` lines, Claude Code won't call that hook either.

Check each event name against [the types for your build](#get-the-types-for-your-build), because validation doesn't catch every typo. For example, `tool.calls` fails with `"tool.calls" is not an event`, but `tol.call` passes validation and the mod then doesn't load.

Follow these rules so that static analysis can find every hook and call:

* Write each mods API call in full: `$`, the namespace, then the method, as in `$.store.get('notes')`. Don't assign `$` or one of its namespaces to a variable, destructure it, or index it with a computed name. `const ui = $.ui` fails with `$.ui is used as a value`.
* Write the event name in each `on` call as a string literal, such as `'tool.call'`. A variable, or a loop over a list of names, fails with `the event name passed to on() is not a string literal`.
* Inside `register`, don't declare a second variable or parameter named `on`. Validation fails with `"on" is declared again (shadowed)`.
* Import only from files inside the plugin directory, by relative path. The one bare import allowed is `claude-code`, for types and a few helpers.
* Use `import` declarations at the top of the file, as in `import { name } from './file.js'`. A dynamic `import()` fails with `a dynamic import(); a hooks module imports its own files with an import declaration`.
* Write every file as an ES module, with `import` and not `require`

#### Pass `$` to your functions

You can pass `$`, the mods API, from a hook to these functions:

* A function declared at the top level of your hook's file
* The `read` and `update` functions that [`$.state`](/docs/en/plugins/mods/interface#keep-state) uses
* A function you import from another of your files and declare there with the `function` keyword, as in `export function loadNotes($) { ... }`. Requires Claude Code v2.1.299 or later. An imported arrow function fails with `a name bound to a function expression, outside the hook's own file`.

Passing `$` to a method or to a function defined inside the hook fails validation.

### Add a namespace to the mods API

To add a namespace to the mods API, return it from an [`engine.create`](/docs/en/plugins/mods/reference#other-mods) hook in your `register` function.

This hook adds `$.greeter.hello`:

```javascript theme={null}
on('engine.create', async ($, e, next) => {
  const api = await next(e)
  return { ...api, greeter: { hello: async ({ name }) => 'Hello, ' + name } }
})
```

### Test the mod

You can write automated tests for a mod and run them from your shell with `claude plugin test`, with no session, sign-in, or network. A test fires the events your hooks handle and checks what the hooks did.

This test fires two tool calls, runs `/tally`, and checks that the reply counts both. Save it as `first-mod/tests/first-mod.test.ts`:

```typescript first-mod/tests/first-mod.test.ts theme={null}
import { expect, test } from 'claude-code/testing'

test('/tally reports the tool calls the mod has seen', async ($, on) => {
  // Answer each tool call in Claude Code's place, so no tool runs
  on('tool.call', () => ({ result: 'ok' }))

  // Fire two tool calls, which the mod's tool.call hook counts
  await $.tool.call({ tool: 'Bash', command: 'ls' })
  await $.tool.call({ tool: 'Read', file_path: 'README.md' })

  // Run /tally and check the text its hook returns
  const answer = await $.command.run({ command: 'tally', args: '' })
  expect(answer.text).toBe('Claude has made 2 tool calls since this mod loaded')
})
```

In your shell, run the tests from the `first-mod` directory:

```bash theme={null}
claude plugin test
```

The output names each test and whether it passed, with timings that vary from run to run:

```text theme={null}
tests/first-mod.test.ts:
(pass) /tally reports the tool calls the mod has seen [22.87ms]

 1 pass
 0 fail
Ran 1 test across 1 file. [0.19s]
```

[Test a mod](/docs/en/plugins/mods/test) covers stubbing a model call or the store, and testing timers and drawings.

## Share your mod

A mod is a plugin, so you version it in the manifest and people install and update it with the `/plugin` commands. How you share it depends on who it's for:

* **A few people**: send them the plugin's directory or a `.zip` of it. See [Share a plugin without a marketplace](/docs/en/plugins/publish#share-a-plugin-without-a-marketplace)
* **Your team**: list it in [your own marketplace](/docs/en/plugins/publish#publish-through-your-own-marketplace), such as a private repository with one directory for each plugin. To add that marketplace for everyone who works in a repository, [register it in the repository's settings](/docs/en/plugins/host-marketplace#register-the-marketplace-for-everyone-in-a-repository)
* **Your whole organization**: an administrator can [install your organization's mods](/docs/en/plugins/mods/admin#install-your-organizations-mods) through managed settings
* **Anyone**: make your marketplace's repository public, or [submit the plugin to Anthropic's directory](/docs/en/plugins/publish#submit-to-anthropics-directory), which accepts a mod only from [a Verified organization](https://claude.com/docs/directory/publish#prepare-for-review)

Before you share the mod, run `claude plugin validate` on its directory. Validation fails if the manifest's `name` is [reserved for Anthropic's own plugins](/docs/en/plugins/manifest-reference#name), such as one that starts with `claude-`.

## Next steps

* [Draw in the interface](/docs/en/plugins/mods/interface): open a pane, draw above the prompt, and add buttons and text fields
* [React to events](/docs/en/plugins/mods/events): hook tool calls, prompts, and turns
* [Use the mods API](/docs/en/plugins/mods/api): add commands and tools, call a model, and run work on a timer
* [Test a mod](/docs/en/plugins/mods/test): stub what Claude Code would answer, and test timers and drawings
* [Troubleshoot a mod](/docs/en/plugins/mods/troubleshoot): the reasons a mod does nothing, and the debug log
* [Read the source of built-in mods](/docs/en/plugins/mods/overview#read-the-source-of-built-in-mods): complete plugins, each with its hooks module and tests