# React to events with a mod
Source: https://code.claude.com/docs/en/plugins/mods/events

Handle Claude Code events from a mod: observe, rewrite, or answer tool calls, prompts, and turns, filter which events a hook handles, and plan for other mods.

A hook is an event handler, a function that Claude Code runs when a named event happens. Events include tool calls, submitted prompts, model requests, and the start or end of a session. Register a hook with the [`on(eventName, handler)`](/docs/en/plugins/mods/reference#the-hook-function) function.

Build your [first mod](/docs/en/plugins/mods/create) before you start here. For every event and its exact fields, see the [type declarations](/docs/en/plugins/mods/reference#look-up).

## How a hook handles an event

A hook sits between an event and what Claude Code would do about it, so it can observe the event, rewrite it, or answer it itself. It receives three arguments: the [mods API](/docs/en/plugins/mods/api) as `$`, the event as `e`, and the next handler as `next`. The handlers for an event form a middleware chain. `next(e)` calls the next handler, which is another mod's hook or, at the end of the chain, Claude Code's own behavior, and it resolves to the result. What your hook does with `next` decides which of the three it does.

### Observe an event

To observe an event without changing it, do your work and return `next(e)`. This hook logs each tool Claude is about to use:

```javascript theme={null}
on('tool.call', async ($, e, next) => {
  // Runs before the tool does
  $.ui.log('Claude is about to use ' + e.tool)
  // Pass the event on unchanged
  return next(e)
})
```

Before each tool runs, a dim line such as `my-mod: Claude is about to use Bash` appears in the transcript, where `my-mod` is your plugin's name.

To act after the event, `await next(e)`, do your work, and return the result. This hook logs each tool after it has run:

```javascript theme={null}
on('tool.call', async ($, e, next) => {
  // Let the tool run, and wait for its result
  const result = await next(e)
  // Runs after the tool does
  $.ui.log(e.tool + ' finished')
  // Give the result back unchanged
  return result
})
```

The line now appears after each tool finishes. Claude reads the same result either way, because the hook returns what `next(e)` resolved to.

### Rewrite an event

To change what Claude Code acts on, call `next` with a modified copy of the event.

This hook trims a prompt before it's sent:

```javascript theme={null}
on('prompt.submit', async ($, e, next) => {
  // Pass on a copy of the event with its text changed
  return next({ ...e, text: e.text.trim() })
})
```

For a prompt typed as plain text, later handlers and Claude receive the trimmed prompt.

### Answer an event

To handle an event yourself, return a result without calling `next`. That short-circuits the chain, so later mods and Claude Code's own behavior don't run. This hook refuses every Bash command:

```javascript theme={null}
on('tool.call', { tool: 'Bash' }, async () => {
  // No call to next, so the command never runs
  return { deny: 'Bash is turned off in this project. Use the file tools.' }
})
```

When Claude calls the Bash tool, the command doesn't run, and Claude reads the `deny` text. Each event has its own result shape, which the [type declarations](/docs/en/plugins/mods/reference#look-up) list.

### Filter which events a hook handles

To run a hook for some events only, pass a filter as the second argument to `on`. Claude Code calls the filter a matcher. It's an object whose fields are compared with the event's, and the hook runs only when every field matches. A field can be a value, an array of allowed values, or a regular expression.

Each line in this example registers the same function, `hook`, for a narrower set of tool calls:

```javascript theme={null}
// A string matches one value: Bash calls only
on('tool.call', { tool: 'Bash' }, hook)
// An array matches any value in it: Edit calls and Write calls
on('tool.call', { tool: ['Edit', 'Write'] }, hook)
// A regular expression matches by pattern: every tool of one MCP server
on('tool.call', { tool: /^mcp__github__/ }, hook)
```

`hook` runs once for a Bash, Edit, or Write call, and once for a call to a tool whose name starts with `mcp__github__`. A call to any other tool, such as Read, matches none of the three, so `hook` doesn't run for it.

The event name can be a wildcard. `'classic.*'` matches every [settings hook event](#hook-the-settings-hook-events). `'*'` matches most events, but not the [telemetry events](/docs/en/plugins/mods/reference#telemetry), which take their own name and a `{ to: 'collector' }` filter.

Register each event once per matcher. If you call `on` twice for `session.start` with no matcher, the module fails to load with `on("session.start") is registered twice without a matcher`. Put everything your mod does at session start in one hook.

#### Hook other mods' drawings and controls

To hook another mod's controls, panes, or row above the prompt, pass a matcher with `plugin`. Use the mod's name without its marketplace, as in `{ plugin: 'other-mod' }`, or `{ plugin: '*' }` for every mod. Without `plugin`, a hook on `ui.press`, `ui.input`, `ui.select`, or `ui.focus` doesn't run for other mods' controls, and a `ui.render` hook skips their panes and their rows above the prompt.

A hook on a wildcard with no matcher, such as `on('*', hook)` or `on('ui.*', hook)`, still runs for every mod. A wildcard with a matcher needs `plugin` too.

> [!NOTE]
>
> `{ plugin: '*' }` requires Claude Code v2.1.323 or later. Before v2.1.323, a hook with no `plugin` ran for every mod, and a hook with `{ plugin: '*' }` didn't run. To match every mod on both versions, use `{ plugin: /./ }` on `ui.press`, `ui.input`, and `ui.select`. For `ui.focus` and `ui.render`, use `on('ui.*', hook)` and check the event's name in `next.event`, as in `if (next.event !== 'ui.focus') return next(e)`.

## Hook what Claude is doing

Handle these events to see or change a tool call, a prompt, a turn, or a settings read as it happens. For every event and what a hook can return, see the [type declarations](/docs/en/plugins/mods/reference#look-up).

### Guard or change a tool call

A `tool.call` hook sees each tool Claude is about to use, so it can refuse the call, change its arguments, or let it through. `tool.call` fires when Claude Code is about to run a tool, including calls a subagent makes and calls to MCP tools. `e.tool` is the tool's name and the tool's arguments are fields of `e`, such as `e.command` for Bash. When you call `next(e)`, Claude Code runs the permission check and then the tool.

To block a shell command, list both the Bash tool and the [Monitor tool](/docs/en/tools-reference#monitor-tool) in your hook's [matcher](#filter-which-events-a-hook-handles), because Claude can run shell commands with either one. If anyone runs your mod on Windows or with the [PowerShell tool](/docs/en/tools-reference#powershell-tool) turned on, add `'PowerShell'` to the matcher too.

This hook refuses a Bash or Monitor call that runs `git push --force`, but it misses other spellings such as `git push -f`:

```javascript theme={null}
// The matcher limits the hook to Bash and Monitor calls
on('tool.call', { tool: ['Bash', 'Monitor'] }, async ($, e, next) => {
  // e.command is the shell command. A Monitor call that watches a WebSocket has none, so fall back to ''
  if (/git push .*--force/.test(e.command ?? '')) {
    // Returning without calling next answers the event, so the command never runs
    return { deny: 'Force pushes are not allowed in this repository. Push to a new branch instead.' }
  }
  // Every other call goes on to the permission check and then to the tool
  return next(e)
})
```

When Claude calls the Bash or Monitor tool with `git push --force`, the command doesn't run and no permission prompt appears. Claude reads the `deny` text, so write it as an instruction Claude can act on.

If this hook throws or times out, Claude Code skips it and the command goes on as it would without the mod. To refuse the command instead, [add a `.catch` handler](#handle-a-hook-that-fails) to the hook.

To act after a tool has run, `await next(e)`, do your work, and return what `next` gave you. This hook logs each `.mdx` file Claude changes, with [`$.ui.log`](/docs/en/plugins/mods/api#show-something-without-starting-a-turn), which adds a dim line to the transcript that Claude doesn't read:

```javascript theme={null}
on('tool.call', { tool: ['Edit', 'Write'] }, async ($, e, next) => {
  // Wait for the permission check and the tool, and keep what they produced
  const result = await next(e)
  // A refused or failed call has deny or isError set
  const changed = !result.deny && !result.isError
  if (changed && e.file_path.endsWith('.mdx')) $.ui.log('Claude changed ' + e.file_path)
  // Return the result as it came, so Claude reads what the tool returned
  return result
})
```

After Claude edits or writes an `.mdx` file, a dim line in the transcript names the file. Nothing is logged for another kind of file, or for a call that was refused or failed. Claude's view of the call doesn't change, because the hook returns the result it received.

Your hook can also change a call, retry it, answer it itself, or withhold its result:

* **Change the call**: pass changed arguments to `next`.
* **Retry the call**: call `next(e)` again. A hook that sees `isError` on the first result can run the tool a second time and return that result.
* **Answer the call yourself**: return an object with a `result` field, without calling `next`, and for a built-in tool, give `result` the shape that tool's own result has in [the types for your build](/docs/en/plugins/mods/create#get-the-types-for-your-build). No permission prompt appears and the tool doesn't run, so the result you return is all Claude learns about what happened.
* **Withhold the result from Claude**: return `{ deny: reason }` after `await next(e)`. Claude reads your reason in place of what `next` returned. When the tool ran, the deny keeps its result from Claude and undoes nothing the tool did. When the tool ran and succeeded, the reason follows a note such as `Bash ran, and a plugin withheld its result:`.

Hooks in [managed settings](/docs/en/server-managed-settings) run before any mod's `tool.call` hook. When a managed hook blocks the call, no mod's `tool.call` hook runs for that call.

#### Hold a tool call until the user decides

To ask the user a question before a tool runs, call the `$.ui.ask` method in a `tool.call` hook and wait for the answer.

The hook in this example asks the user before Claude runs one of these commands with the [Bash or Monitor tool](#guard-or-change-a-tool-call):

* `rm -r` and `rm -rf`
* `git reset --hard`
* `git push` with `--force`

The hook finds these commands with the `RISKY` pattern, which misses other spellings such as `git push -f`:

```javascript theme={null}
const RISKY = /\brm\s+-rf?\b|\bgit\s+reset\s+--hard\b|\bgit\s+push\b.*--force/

export function register(on) {
  on('tool.call', { tool: ['Bash', 'Monitor'] }, async ($, e, next) => {
    // Let every other command through without a question
    if (!RISKY.test(e.command ?? '')) return next(e)
    // Start from the safe answer, so a question nobody answers refuses the command
    let answer = 'Refuse'
    try {
      // The tool call waits here until the user picks one of the two labels
      answer = await $.ui.ask('Run this command? ' + e.command, ['Run it', 'Refuse'])
    } catch {
      // The user dismissed the question, or this is a claude -p run with nobody to ask
    }
    if (answer !== 'Run it') {
      // Answer without calling next, so the command doesn't run
      return { deny: 'The user declined this command. Ask before trying a different approach.' }
    }
    return next(e)
  })
}
```

When Claude tries a command such as `rm -rf build`, the question appears with the command in it, and the command waits for the answer:

* **The user picks Run it**: the hook calls `next(e)`, and the usual permission check still runs after it
* **The user picks Refuse**: the command doesn't run, and Claude reads the `deny` text
* **The user types an answer**: `$.ui.ask` resolves to the typed text. The hook compares it with `Run it`, so any other text refuses the command.
* **Nobody answers**: `$.ui.ask` rejects in a `claude -p` run or when the user dismisses the question, so the `catch` block leaves the answer at `Refuse`

Keep the wait inside `$.ui.ask`, because that time doesn't count against the hook's [time limit](/docs/en/plugins/mods/reference#limits). Time spent awaiting a promise of your own does count.

Claude Code skips a hook that times out, so the held command would run. To refuse it instead, chain [a `.catch` handler](#handle-a-hook-that-fails) onto the registration that `on` returns. That handler is separate from the `catch` block inside the hook.

#### Approve or refuse a tool call before the user is asked

To decide whether a tool call may run, handle `tool.check`, the event where Claude Code makes that decision.

For a fixed command or path, use a [permission rule](/docs/en/permissions#permission-rule-syntax) such as `Bash(npm test)`, which takes no code. Handle `tool.check` when the decision depends on what's true at that moment, such as the current Git branch or a value another hook recorded.

* **What to return**: to decide the call yourself, return an object of your own, such as `{ decision: 'allow' }` or `{ decision: 'deny', reason }`. To leave the decision alone, return what `await next(e)` gives you.
* **What `await next(e)` gives you**: Claude Code's own decision, as an object whose `decision` is `allow`, `ask`, or `deny`. No permission prompt appears while `next(e)` runs.
* **Arguments**: `e.input` holds the tool's arguments, such as `command` for Bash
* **When `tool.check` fires**: after the [`PreToolUse` hooks](/docs/en/hooks#pretooluse) run, and before the permission prompt, [auto mode](/docs/en/permission-modes#eliminate-prompts-with-auto-mode)'s classifier, or a [`PermissionRequest`](/docs/en/hooks#permissionrequest) hook

This hook refuses a [Bash or Monitor](#guard-or-change-a-tool-call) call that runs `git push` while the current branch is `main`:

```javascript theme={null}
on('tool.check', { tool: ['Bash', 'Monitor'] }, async ($, e, next) => {
  // Claude Code's own decision
  const decided = await next(e)
  if (!e.input.command?.includes('git push')) return decided
  const branch = await $.process.run(['git', 'branch', '--show-current'])
  if (branch.stdout.trim() !== 'main') return decided
  return { decision: 'deny', reason: 'Push from a branch other than main' }
})
```

The hook denies `git push` on `main` and passes every other call through:

* **On `main`**: the hook returns `deny`, even when a rule allows `git push`
* **On another branch, and for other commands**: the call gets the decision it would get without the mod
* **The hook throws or times out**: the call also gets the decision it would get without the mod. To refuse the call instead, [add a `.catch` handler](#handle-a-hook-that-fails) that returns `{ decision: 'deny', reason: 'the reason' }`.

The hook matches the text of the command, so treat it as a reminder for Claude. To block pushes to `main` for everyone, protect the branch on your Git host.

> [!NOTE]
>
> A `tool.check` hook can also return `allow` or `ask`. In [plan mode](/docs/en/permissions#hook-approvals-in-plan-mode), for a call that isn't read-only, such as a file edit, your hook can tighten the decision `next(e)` returns but can't loosen it. For the permission rules and `PreToolUse` hook decisions your hook's `allow` can't replace, see [Extend permissions with hooks](/docs/en/permissions#precedence-among-rules-hooks-and-mods).

#### Check whether a tool call is read-only

In a [`tool.check`](#approve-or-refuse-a-tool-call-before-the-user-is-asked) hook, `e.isReadOnly` is `true` when the tool reports the call as read-only. Otherwise the field is absent, not `false`. `e.isReadOnly` requires Claude Code v2.1.304 or later.

Some tools, such as Read, Grep, Glob, and WebSearch, report every call as read-only. Bash and MCP tools report a call as read-only in these cases:

* **Bash**: the command passes Claude Code's built-in [read-only command check](/docs/en/permissions#read-only-commands)
* **An MCP tool**: the server sets the tool's `readOnlyHint` annotation to `true`

The value is the tool's own report, so don't approve a call on this field alone. For example, WebFetch and Agent calls report as read-only, though [WebFetch](/docs/en/tools-reference#webfetch-tool-behavior) requests a URL and [Agent](/docs/en/tools-reference#agent-tool-behavior) starts a subagent that runs tools of its own.

This hook returns an `ask` for every `mcp__github__` call that isn't read-only and wasn't already denied:

```javascript theme={null}
on('tool.check', { tool: /^mcp__github__/ }, async ($, e, next) => {
  const decided = await next(e)
  // Read-only calls and denied calls pass through unchanged
  if (e.isReadOnly || decided.decision === 'deny') return decided
  return { decision: 'ask', reason: 'This tool can change the GitHub repository' }
})
```

#### Filter a `tool.check` hook by whether the call is read-only

To limit which calls your hook handles by [`e.isReadOnly`](#check-whether-a-tool-call-is-read-only), use the [matcher](#filter-which-events-a-hook-handles) for read-only calls and the hook body for the rest:

* **Read-only calls only**: add `isReadOnly: true` to the matcher, as in `on('tool.check', { tool: 'Bash', isReadOnly: true }, hook)`
* **Calls that aren't read-only**: test `e.isReadOnly` in the hook body, as the [`mcp__github__` example](#check-whether-a-tool-call-is-read-only) does. If you put `isReadOnly: false` in a matcher, your hook never runs.

### Rewrite or add to a prompt

To rewrite a prompt or add to it, handle `prompt.submit`, read the prompt from `e.text`, and return a value from this table:

| To do this | Return this |
| :- | :- |
| Rewrite a prompt typed as plain text. The transcript and your [prompt history](/docs/en/interactive-mode#command-history) show the new text. | `next({ ...e, text: newText })` |
| Add text only Claude reads | `next({ ...e, context: [...(e.context ?? []), extraText] })` |
| Stop the prompt from being sent | `{ drop: 'the reason' }` |

This hook adds the current branch name for Claude when a prompt mentions a pull request:

```javascript theme={null}
on('prompt.submit', async ($, e, next) => {
  // Pass on a prompt that doesn't mention a pull request as it is
  if (!/\bPR\b|pull request/i.test(e.text)) return next(e)
  const git = await $.process.run(['git', 'branch', '--show-current'])
  // Outside a git repository the command fails, so there's no branch to add
  if (git.exitCode !== 0) return next(e)
  // Keep any context an earlier hook added, and add one more line for Claude
  return next({ ...e, context: [...(e.context ?? []), 'Current branch: ' + git.stdout.trim()] })
})
```

When you send a prompt such as `open a PR for this change`, your message looks the same in the transcript, and Claude also reads a line such as `Current branch: feature/auth`.

#### Stop a prompt

To stop a prompt, return `{ drop: 'the reason' }` from your `prompt.submit` hook without calling `next`. The user gets the text back in the prompt input and sees `Prompt dropped by a hook:` followed by your reason.

Some prompts still go through, for example:

* **Late drop**: if you return `drop` after `next(e)` has let the prompt through, the hook [fails](#handle-a-hook-that-fails) with a message that includes `a drop after its next() was answered`. Decide whether to drop before you call `next`.
* **Failed hook**: if your hook throws or times out before it calls `next`, Claude Code skips the hook. To stop the prompt instead, [add a `.catch` handler](#handle-a-hook-that-fails).
* **Forked skill**: your hook doesn't run for the `/command` of a [skill with `context: fork`](/docs/en/skills#run-skills-in-a-subagent). To stop the command, return `{ text: 'the reason' }` from a [`command.run`](/docs/en/plugins/mods/api#add-a-command) hook without calling `next`.

#### Change command arguments

To change a `/command`'s arguments, return `next({ ...e, args: newArgs })` from a [`command.run`](/docs/en/plugins/mods/api#add-a-command) hook.

Then, in any `prompt.submit` hook that rewrites `text`, skip the rewrite for commands, when `e.command` is set. `e.command` requires Claude Code v2.1.299 or later.

#### Change system prompt, context, or skill text

[Other events](/docs/en/plugins/mods/reference#prompts-and-what-claude-reads) cover the rest of what Claude reads: `prompt.section` for each section of the system prompt, `prompt.context` for the context sent with the first message, and `skill.prompt` for a skill's text. To change a section after a conversation has started, see [Send a changed system prompt section or tool description](/docs/en/plugins/mods/reference#break-prompt-cache).

In a `skill.prompt` hook, you can also read which plugin or file the skill came from, in `e.pluginName` and `e.path`. Those fields require Claude Code v2.1.299 or later.

### Follow a turn

A turn is everything Claude does in answer to one prompt. Handle `turn.start`, `turn.step`, and `turn.complete` to follow one:

| Event | When it fires | What a hook can do |
| :- | :- | :- |
| `turn.start` | A turn begins. A subagent's turn fires it with `e.agentId` set, which requires Claude Code v2.1.299 or later. | Observe. `e.turnId` identifies the turn in the other two events. |
| `turn.step` | Claude Code is about to send one request to the model. A turn with tool calls has several. `e.agentId` is set for a subagent's request. | Read each request's token usage, send it to a different model with `next({ ...e, model })`, or answer without calling the model |
| `turn.complete` | The turn ended, including a turn the user interrupted, where `e.isAborted` is `true`. `e.reason` is `answer`, `aborted`, `refusal`, or `error`. `e.answer` is Claude's final text, `e.durationMs` how long it took, and `e.usage` the turn's token totals. A subagent's turn fires it with `e.agentId` set. | Observe. In the main conversation, return an object with a `text` field, such as `{ text: 'Done in 12 seconds' }`, to show a line under the answer. |

Write a `turn.step` hook as an async generator, because the event streams. `yield* next(e)` forwards the response as it streams and evaluates to the finished result. This hook logs how much of each request the Claude API served from the [prompt cache](/docs/en/prompt-caching):

```javascript theme={null}
// function* makes the hook a generator, which can pass the response on piece by piece
on('turn.step', async function* ($, e, next) {
  // Send the request, forward each piece as it arrives, and keep the finished result
  const result = yield* next(e)
  // Skip a result that reports no token counts
  if (result.usage) {
    $.ui.log('cache read ' + result.usage.cache_read_input_tokens + ' · wrote ' + result.usage.cache_creation_input_tokens)
  }
  // Return the result unchanged, so the turn continues as usual
  return result
})
```

Claude's response streams to the screen as it does without the mod. After each request finishes, a dim line in the transcript gives the number of tokens read from the cache and the number written to it. A turn with tool calls has several requests, so it adds several lines.

`result.usage` holds the token counts the Claude API reports for a request, plus the `model` that answered: `input_tokens`, `output_tokens`, `cache_read_input_tokens`, and `cache_creation_input_tokens`. The hook runs for subagents' requests too, so check `e.agentId` when you want only the main conversation.

To see the tool calls that the API ran itself during the request, such as calls to the [advisor tool](/docs/en/advisor), read `result.serverToolUses`. Claude Code doesn't run these calls, so no `tool.call` or `tool.check` hook fires for them. The field is absent when the response has no such calls, and it requires Claude Code v2.1.290 or later.

#### Send a request to a different model

If a `turn.step` request fails with a model error when `model` is an alias such as `haiku`, update to Claude Code v2.1.309 or later, or use a full model id. Before v2.1.309, an alias went out as written.

To send a request to a different model, pass `next` the event with `model` changed, as in `yield* next({ ...e, model: 'haiku' })`.

### Change the settings that Claude Code or a mod reads

Use a `settings.read` hook to change the settings that Claude Code or a mod reads, or to refuse the request for them. The hook runs when:

* **A mod reads settings**: the mod calls [`$.settings.read`](/docs/en/plugins/mods/api#read-one-source-or-one-key).
* **Claude Code reads settings**: your hook first runs when Claude Code merges the session's settings, after the session's mods load. It runs again when settings or loaded plugins change.

These limits apply to your hook:

* **The built-in guard**: on a Team or Enterprise login or a managed machine, the [guard](/docs/en/plugins/mods/admin#know-what-happens-by-default) can skip this hook in a mod you install or load with `--plugin-dir`. If the [debug log shows the guard skipped your hook](/docs/en/plugins/mods/troubleshoot#settings-read-key-no-effect), ask your organization's administrator to [install the mod as one of the organization's mods](/docs/en/plugins/mods/admin#install-your-organizations-mods).
* **The version**: your hook needs Claude Code v2.1.304 or later to use the `e.layers` field or to run when Claude Code reads settings.

#### What a `settings.read` hook receives

| Field | Type | What it holds |
| :- | :- | :- |
| `e.layers` | array | One `{ source, settings }` object for each source in use that holds settings, lowest [precedence](/docs/en/settings#settings-precedence) first: `plugin`, `user`, `project`, `local`, `flag`, `policy`. Empty in `claude plugin test`. |
| `e.source` | string | The one source a mod asked for, as in `$.settings.read({ source: 'policy' })`. `e.layers` then contains that layer alone. Absent when Claude Code or a mod reads the merged settings. |

In `e.layers`, `plugin` holds settings that enabled plugins supply, and is a layer name only, not a `source` you can pass to `$.settings.read`. `flag` holds the settings passed with `--settings`, and `policy` holds managed settings.

#### Tell whether Claude Code or a mod is reading settings

Check [`next.origin`](/docs/en/plugins/mods/reference#the-hook-function):

* **Claude Code**: `{ plugin: 'engine', tier: 'core' }`
* **A mod**: `plugin` is the calling mod's name

#### What a `settings.read` hook can return

To leave the settings as they are, have your `settings.read` hook return [`next(e)`](#settings-read-next)'s result unchanged.

To change the settings or refuse the request, return one of these:

| Return | When [Claude Code reads settings](#settings-read-hook) | When a mod reads settings |
| :- | :- | :- |
| `{ value }` | For each key changed, you replace its whole value in the session's merged settings, if yours [fits the key's schema](/docs/en/plugins/mods/troubleshoot#settings-read-key-refused) | That mod's call resolves to your `value`, or to the `key` it asked for taken from your `value`, so return a whole object and not an array |
| `{ deny: reason }` | The session keeps the settings as they were merged before any hook answered, and the [debug log records your `reason`](/docs/en/plugins/mods/troubleshoot#settings-read-refused) | That mod's call rejects with `<calling mod>: $.settings.read: <reason>` |

When Claude Code reads settings, these limits apply to the `{ value }` you return:

* **A key you omit is unset**: build your result from [`next(e)`'s `value`](#settings-read-next).
* **You can't change some keys**: changing a key that Claude Code reads from each source separately, such as `env`, [has no effect](/docs/en/plugins/mods/troubleshoot#settings-read-key-no-effect).

#### What `next(e)` gives a `settings.read` hook

`next(e)` resolves to `{ value }` or to `{ deny }`:

* **`{ value }`**: `value` is the merged settings, or one source's settings when [`e.source`](#settings-read-receives) is set. If a hook that [runs after yours](#the-order-mods-run-in) returned a `{ value }` of its own, you get that hook's `value` instead.
* **`{ deny }`**: a hook that runs after yours refused the request. Return that `{ deny }` unchanged.

#### Change one setting from a `settings.read` hook

To change one key from a `settings.read` hook, spread the `value` from [`next(e)`](/docs/en/plugins/mods/reference#the-hook-function) and set that key.

This hook turns off [`spinnerTipsEnabled`](/docs/en/settings-reference#spinnertipsenabled) in the merged settings, whether Claude Code or a mod reads them:

```javascript theme={null}
on('settings.read', async ($, e, next) => {
  const read = await next(e)
  // Pass through a read of one source, so that only the merged settings change.
  // Pass through a { deny } from a later hook too: it has no value.
  if (e.source || !read.value) return read
  // Keep every other key and change this one
  return { value: { ...read.value, spinnerTipsEnabled: false } }
})
```

If the key doesn't change, see [why a key doesn't take effect](/docs/en/plugins/mods/troubleshoot#settings-read-key-no-effect).

### Handle the settings hook events

To handle a [settings hook event](/docs/en/hooks#hook-events), add the `classic.` prefix to its name, as in `classic.Stop`.

On a Team or Enterprise login or a managed machine, the [built-in guard](/docs/en/plugins/mods/admin#know-what-happens-by-default) [skips `classic.` hooks in a mod you install](/docs/en/plugins/mods/admin#hooks-the-guard-passes-over) by default.

On `classic.PreToolUse`, `e` describes only the tool call: the tool's name in `e.tool` and a built-in tool's arguments as fields, such as `e.command` for Bash. On other events, `e` has the fields their settings hooks read from stdin.

This hook uses `Stop`, which fires when Claude finishes responding, to log where the session's transcript is saved:

```javascript theme={null}
on('classic.Stop', async ($, e, next) => {
  // e has the same fields a Stop hook in a settings file reads from stdin
  $.ui.log('Transcript saved at ' + e.transcript_path)
  // Pass the event on, so Stop hooks in your settings files still run
  return next(e)
})
```

Each time Claude finishes responding, a dim line in the transcript gives the path of the transcript file. The hook returns `next(e)`, so it observes the event and changes nothing about how the turn ends.

## Run alongside other mods

Several mods can handle the same event, and any one of them can fail. If your mod blocks tool calls, check its position in the chain and what happens when its hook fails.

### The order mods run in

Hooks on the same event form one middleware chain. Each mod's `next` calls the following mod's hook, and the last `next` reaches Claude Code's own behavior. The first mod is outermost: it sees the event before the others and the result after them, and it decides whether the others run at all. A later mod can't stop an earlier one from seeing an event.

Claude Code orders the chain by where each mod comes from:

1. The built-in guard `sec-default@builtin` [when it loads](/docs/en/plugins/mods/admin#know-what-happens-by-default), mods your organization lists in the [`prependPlugins`](/docs/en/plugins/mods/admin#install-your-organizations-mods) setting, and then any other mod that counts as your organization's and isn't in the `appendPlugins` setting
2. Mods you install
3. Mods your organization lists in `appendPlugins`
4. Other mods built into Claude Code

Among the mods you install, a mod runs before the mods it lists under `dependencies` in its manifest. Within one module, hooks run in the order `register` called `on`.

#### Where settings hooks run in the order

The `PreToolUse` hooks configured in settings files also run during a tool call, at fixed points in the chain of mods:

* **`PreToolUse` hooks from managed settings**: run before the first mod's `tool.call` hook. When a managed hook blocks the call, no mod's `tool.call` hook runs for that call.
* **`PreToolUse` hooks from every other settings file and from plugins' `hooks/hooks.json`**: run after the last mod calls `next`, as part of Claude Code's own behavior. A mod that answers `tool.call` without calling `next` keeps them from running, and a mod that calls `next` sees their decision in the result it returns.

[`tool.check`](#approve-or-refuse-a-tool-call-before-the-user-is-asked) fires after the `PreToolUse` hooks have run. For the permission rules and `PreToolUse` hook decisions a `tool.check` hook's `allow` can't replace, see [Extend permissions with hooks](/docs/en/permissions#precedence-among-rules-hooks-and-mods).

### Handle a hook that fails

A hook that fails doesn't break the session, and you can decide what happens instead. When a hook with no `.catch` handler throws, times out, or returns a result of the wrong shape, what happens next depends on whether it had called `next`:

* **It failed before calling `next`**: Claude Code skips it, and the next handler runs in its place
* **It failed after `next` resolved**: that result stands, and nothing runs a second time

One line names the mod, the event, and the reason, such as `my-mod: tool.call hook skipped: threw Error: boom`. Where you read it depends on the session, as [Find out why a mod does nothing](/docs/en/plugins/mods/troubleshoot#find-out-why-a-mod-does-nothing) lists. A `ui.render` hook whose [tree doesn't validate](/docs/en/plugins/mods/interface#build-a-tree-from-elements) counts as one that returned the wrong shape.

To make a hook that blocks calls fail closed, add a `.catch` error handler that answers in its place. Here, `guard` is your hook function, and the handler tests [`next.called`](/docs/en/plugins/mods/reference#the-hook-function) to tell whether `guard` had already called `next` when it failed:

```javascript theme={null}
// on returns a registration, and .catch attaches a handler to that one hook
on('tool.call', { tool: ['Bash', 'Monitor'] }, guard).catch(async ($, e, next) => {
  // guard had already called next, so return what came back
  if (next.called) return next(e)
  // next.error.kind says why the handler was asked, such as 'throw' or 'timeout'
  return { deny: 'The command guard failed, so this command was not run: ' + next.error.kind }
})
```

When `guard` throws or times out on a [Bash or Monitor](#guard-or-change-a-tool-call) call, Claude Code calls the handler with the same event:

* **`guard` failed before it called `next`**: the command doesn't run, and Claude reads the `deny` text with the kind at the end
* **`guard` failed after it called `next`**: the handler's `next(e)` resolves to the result that `guard`'s call produced without running the command again, and Claude reads that result

The handler has a shorter [time limit](/docs/en/plugins/mods/reference#limits) of its own. If the handler itself throws or times out, Claude Code skips the hook as if it had no handler. When `guard` hadn't called `next`, the command then goes on as it would without the mod.

The same handler shape fits a guard on `prompt.submit` or `config.set`. When `next.called` is false, return the refusal for that event: `{ drop: 'the reason' }` for `prompt.submit`, `{ deny: 'the reason' }` for `config.set`.

At `tool.check` and `plugin.register`, a refusal returned after `next` resolved still holds, so return it without testing `next.called`:

* **`tool.check`**: return `{ decision: 'deny', reason: 'the reason' }`
* **`plugin.register`**: return `{ refuse: 'the reason' }`. On v2.1.326 or later, the other mod's whole plugin then stays out. To stop only the mod, see [Refuse mods when your check fails](/docs/en/plugins/mods/admin#refuse-mods-when-your-check-fails).

At `tool.call`, a `deny` returned after `next` resolved [withholds the result from Claude](#guard-or-change-a-tool-call).

## Next steps

* [Use the mods API](/docs/en/plugins/mods/api): add commands and tools, call a model, and run work on a timer
* [Draw in the interface](/docs/en/plugins/mods/interface): show what your hooks collect in a pane or above the prompt
* [Test a mod](/docs/en/plugins/mods/test): fire any of these events from a test
* [Mods reference](/docs/en/plugins/mods/reference): where to look up an event, and the limits