# Interface gallery for mods
Source: https://code.claude.com/docs/en/plugins/mods/gallery

See the interface elements a Claude Code mod can draw, such as text, buttons, fields, Markdown, code, and diffs, with sample code and terminal screenshots.

A mod draws its interface from elements: text, boxes, buttons, fields, and a few that format content for you. The samples here show the code that draws an element, and most come with a screenshot of the result in a terminal pane, so you can pick an element by how it looks.

To learn how drawing works, start with [Draw in the interface](/docs/en/plugins/mods/interface). For which apps draw each element, see [Build a tree from elements](/docs/en/plugins/mods/interface#build-a-tree-from-elements). The [type declarations](/docs/en/plugins/mods/reference#look-up) list every prop.

## Try a sample

The samples on this page are snippets, not whole mods. Each one is the code for one element and anything nested inside it.

To see a sample in your own terminal, create the small mod in these steps and paste the sample into it. The mod adds a `/gallery` command that opens a pane and draws the sample there. A [pane](/docs/en/plugins/mods/interface#pick-where-to-draw) is a sidebar beside the transcript in a wide fullscreen terminal, or a framed region above the prompt otherwise.

**1. Create the mod**

Create a directory named `gallery` with `.claude-plugin` and `hooks` directories inside it. [Create a mod](/docs/en/plugins/mods/create#write-a-mod-yourself) explains the files.

Save the manifest as `gallery/.claude-plugin/plugin.json`:

```json gallery/.claude-plugin/plugin.json theme={null}
{
  "name": "gallery",
  "version": "0.1.0",
  "description": "Opens a pane that draws one sample",
  "author": { "name": "Your Name" }
}
```

Name your entry point in `gallery/hooks/hooks.json`:

```json gallery/hooks/hooks.json theme={null}
{
  "modules": ["./register.js"]
}
```

Save the code as `gallery/hooks/register.js`. It adds a `/gallery` command that opens a pane, and draws `Plain text` in that pane:

```javascript gallery/hooks/register.js theme={null}
// Stands in for your own callback in the samples that take one
const noop = () => {}
// The Select sample keeps its choice here
let picked = 'md'

// The Raster sample packs its cells with this function
const DEFAULT_COLOR = 0x01000000
function cellsOf(rows) {
  const numbers = rows.flat().flatMap(([char, color]) => [char.codePointAt(0), color, DEFAULT_COLOR])
  return new Uint8Array(Uint32Array.from(numbers).buffer).toBase64()
}

export function register(on) {
  on('session.start', async ($, e, next) => {
    await $.command.register({ name: 'gallery', description: 'Open the sample pane' })
    return next(e)
  })

  on('command.run', { command: 'gallery' }, async ($) => {
    await $.ui.open({ id: 'gallery', focus: true, closeOnEscape: true })
    return {}
  })

  on('ui.render', { component: 'Pane' }, async ($, e, next) => {
    if (e.requestId !== 'gallery') return next(e)
    const { Box, Text, Button, Input, Select, Link, Markdown, Code, Raster, Svg } = $.ui.resolve(e)
    // Replace the element after return with a sample
    return Text({ children: ['Plain text'] })
  })
}
```

**2. Run the mod**

In your shell, start Claude Code from the directory that holds `gallery`:

```bash theme={null}
claude --plugin-dir ./gallery
```

At the Claude Code prompt, run `/gallery`. A pane opens with `Plain text` in it.

**3. Swap in a sample**

Copy a sample from this page. In `register.js`, paste it over `Text({ children: ['Plain text'] })`, so that it follows the `return` keyword, and save the file. Run `/gallery` again to see the new sample.

## Pick an element

The samples are grouped by what you want to put on screen:

* **[Show text](#show-text)**: `Text`, `Markdown`, and `Link`
* **[Show code and changes](#show-code-and-changes)**: `Code`
* **[Arrange elements](#arrange-elements)**: `Box`
* **[Take input](#take-input)**: `Button`, `Input`, and `Select`
* **[Draw pictures](#draw-pictures)**: `Raster`, `Svg`, `Image`, and `Client`

## Show text

Three elements put words on screen: `Text` for your own styling, `Markdown` for content that's already formatted, and `Link` for a URL.

### `Text`

`Text` draws a string with the styles you give it. This sample shows plain text and eight styles, one on each line:

```javascript theme={null}
Box({
  flexDirection: 'column',
  children: [
    Text({ children: ['Plain text'] }),
    Text({ bold: true, children: ['bold'] }),
    Text({ italic: true, children: ['italic'] }),
    Text({ underline: true, children: ['underline'] }),
    Text({ strikethrough: true, children: ['strikethrough'] }),
    Text({ dimColor: true, children: ['dimColor'] }),
    Text({ inverse: true, children: ['inverse'] }),
    Text({ color: 'red', children: ["color: 'red'"] }),
    Text({ backgroundColor: 'blue', children: ["backgroundColor: 'blue'"] }),
  ],
})
```

![A pane with nine lines of text, each named for its style: plain, bold, italic, underline, strikethrough, dimColor in gray, inverse, color red, and backgroundColor blue.](https://mintcdn.com/claude-code/EXkwf0kKMewZsyod/images/mods-el-text-light.png?fit=max\&auto=format\&n=EXkwf0kKMewZsyod\&q=85\&s=90724ce3953d9347b61b6a9266fda451)

`dimColor` draws the text in gray. `backgroundColor` fills only as wide as the text.

### `Markdown`

`Markdown` formats text the way Claude's replies are formatted. Pass the content in `text`, not in `children`:

```javascript theme={null}
Markdown({
  text: '## Release notes\n\nThis build has **two** fixes and one `flag`:\n\n- Faster start\n- Fewer prompts\n\n> Quoted text',
})
```

![A pane with a bold heading, Release notes, then a sentence with one bold word and one colored code word, a two-item list, and a quote drawn in italics with a bar on its left.](https://mintcdn.com/claude-code/EXkwf0kKMewZsyod/images/mods-el-markdown-light.png?fit=max\&auto=format\&n=EXkwf0kKMewZsyod\&q=85\&s=e40eacc4e3fbe06eb003f4463f552ec1)

A heading draws in bold without its `#` marks. Inline code draws in color without its backticks. A quote draws in italics with a bar on its left.

### `Link`

`Link` draws a label followed by its URL:

```javascript theme={null}
Link({ href: 'https://code.claude.com/docs', label: 'Claude Code docs' })
```

![A pane with one line: the label Claude Code docs, then the URL in gray.](https://mintcdn.com/claude-code/EXkwf0kKMewZsyod/images/mods-el-link-light.png?fit=max\&auto=format\&n=EXkwf0kKMewZsyod\&q=85\&s=8217bd2dfb561a8ba57023c6d89ea977)

The terminal draws the URL as text after the label. Whether a click opens it depends on the user's terminal.

## Show code and changes

`Code` draws source text with Claude Code's own syntax colors, or a diff. In the VS Code extension, `Code` shows its `source` as plain text, with none of the colors, line numbers, or diff shading in these screenshots.

### `Code`

Name the `language`, or pass a `path` for Claude Code to infer it from. With `startLine`, the lines are numbered from that number:

```javascript theme={null}
Code({
  language: 'javascript',
  startLine: 1,
  source: "const name = 'mods'\nconsole.log('hello ' + name)",
})
```

![A pane with two numbered lines of JavaScript in syntax colors.](https://mintcdn.com/claude-code/EXkwf0kKMewZsyod/images/mods-el-code-light.png?fit=max\&auto=format\&n=EXkwf0kKMewZsyod\&q=85\&s=4e13f5d506d3fdcc59d6d9524f48d2a9)

The colors come from the user's theme.

### `Code` as a diff

With `format: 'diff'`, `source` is one or more unified diff hunks:

```javascript theme={null}
Code({
  format: 'diff',
  source: '@@ -1,3 +1,3 @@\n # Mods\n-A mod is a plugin.\n+A mod is a plugin that runs code.\n Read on.',
})
```

![A pane with a four-line diff. The removed line is shaded red and the added line green, each with its line number. In the added line, the words that runs code have a stronger shade.](https://mintcdn.com/claude-code/EXkwf0kKMewZsyod/images/mods-el-diff-light.png?fit=max\&auto=format\&n=EXkwf0kKMewZsyod\&q=85\&s=4f12c9f7229ceccd9b4f47479a7235dd)

Claude Code draws line numbers in place of the `@@` line. Where a removed line and an added line are alike, the words that changed get a stronger shade.

## Arrange elements

### `Box`

`Box` lays out what's inside it in a row or a column, and can draw a border. This sample puts a row of words above a bordered box:

```javascript theme={null}
Box({
  flexDirection: 'column',
  gap: 1,
  children: [
    Box({
      flexDirection: 'row',
      columnGap: 4,
      children: [Text({ children: ['a row'] }), Text({ children: ['of three'] }), Text({ children: ['items'] })],
    }),
    Box({
      borderStyle: 'round',
      paddingX: 1,
      children: [Text({ children: ["borderStyle: 'round'"] })],
    }),
  ],
})
```

![A pane with three words in a row, four columns apart, then a blank row, then a rounded border around one line of text. The border runs the full width of the pane.](https://mintcdn.com/claude-code/EXkwf0kKMewZsyod/images/mods-el-box-light.png?fit=max\&auto=format\&n=EXkwf0kKMewZsyod\&q=85\&s=cb9263bb02f5c8afb6e5b8450e0cdadc)

The border stretches to the width of the pane.

## Take input

`Button`, `Input`, and `Select` are controls: the user moves between them with Tab and uses the one that has the focus. [Keyboard focus and hotkeys](/docs/en/plugins/mods/interface#know-which-keys-your-mod-can-receive) covers which keys reach them.

Open a pane with `focus: true` to request keyboard focus for it. Typed letters reach an `Input` once it has the focus. To choose which field has the focus when the pane opens, see [Set a hotkey and the first focus](/docs/en/plugins/mods/interface#set-a-hotkey-and-the-first-focus).

### `Button`

A button runs `onPress`. This sample shows the default form, a `plain` button with a hotkey, and a dim one:

```javascript theme={null}
Box({
  flexDirection: 'column',
  children: [
    Button({ key: 'save', label: 'Save', onPress: noop }),
    Button({ key: 'next', label: 'Next', hotkey: 'n', plain: true, onPress: noop }),
    Button({ key: 'skip', label: 'Skip', dimColor: true, onPress: noop }),
  ],
})
```

![A pane with three buttons, one per line: Save in brackets, n: Next without brackets and with the n in color, and Skip in brackets in gray.](https://mintcdn.com/claude-code/EXkwf0kKMewZsyod/images/mods-el-button-light.png?fit=max\&auto=format\&n=EXkwf0kKMewZsyod\&q=85\&s=8c638c15e12d9736f327dfcaa797b512)

A button that has the focus draws in inverse video. Here the user has pressed Tab twice:

![The same three buttons, with the second one, n: Next, drawn in inverse video.](https://mintcdn.com/claude-code/EXkwf0kKMewZsyod/images/mods-el-button-plain-focused-light.png?fit=max\&auto=format\&n=EXkwf0kKMewZsyod\&q=85\&s=a6224e58d10752a894615047d9824ad9)

### `Input`

An `Input` is a text field that holds one line by default and runs `onSubmit` when the user presses Enter:

```javascript theme={null}
Input({
  key: 'title',
  label: 'Title',
  placeholder: 'Type a title and press Enter',
  value: '',
  submitLabel: 'save',
  onSubmit: noop,
})
```

Without the focus, the field shows its label and its placeholder:

![A pane with one line: the label Title, then the placeholder Type a title and press Enter in gray.](https://mintcdn.com/claude-code/EXkwf0kKMewZsyod/images/mods-el-input-light.png?fit=max\&auto=format\&n=EXkwf0kKMewZsyod\&q=85\&s=7d580be1aaf5507032e1962b9167d725)

With the focus, the label turns bold, a cursor appears, and the `submitLabel` shows after `⏎`:

![The same field with its label in bold, a block cursor on the first letter of the placeholder, and a return sign followed by the word save.](https://mintcdn.com/claude-code/EXkwf0kKMewZsyod/images/mods-el-input-focused-light.png?fit=max\&auto=format\&n=EXkwf0kKMewZsyod\&q=85\&s=dcfcce0174480cc624d06c8521734fe7)

Typing replaces the placeholder:

![The same field holding the typed letters Rel, followed by the return sign and the word save.](https://mintcdn.com/claude-code/EXkwf0kKMewZsyod/images/mods-el-input-typed-light.png?fit=max\&auto=format\&n=EXkwf0kKMewZsyod\&q=85\&s=4eb6d4443763a21415dad4e426bc747a)

Set `rows` to 2 or more for a field that holds several lines, such as a note or a commit message:

```javascript theme={null}
Input({
  key: 'note',
  label: 'Note',
  placeholder: 'Write a note',
  rows: 4,
  onSubmit: noop,
})
```

The terminal and the Desktop app draw the rows. In the VS Code extension, the field holds one line. `rows` requires Claude Code v2.1.301 or later. On earlier versions the field holds one line.

The field takes up the number of rows you set, up to the height of the pane or band it's drawn in. While the field has focus, longer text scrolls inside it.

* In the terminal, Enter still submits. There, the user starts a new line by typing a backslash and then pressing Enter, or by pressing Shift+Enter where [the terminal emulator supports it](/docs/en/terminal-config#enter-multiline-prompts). Those are the same keys as in the prompt.
* In the terminal, Up and Down move between the field's rows. From its first and last row they move to the control before or after.
* `onSubmit` and `onInput` receive the whole text with its lines joined by `\n`.

### `Select`

A `Select` lets the user pick one of several options, and runs `onSelect` with the option's `value`:

```javascript theme={null}
Select({
  key: 'format',
  label: 'Format',
  value: picked,
  options: [
    { value: 'md', label: 'Markdown' },
    { value: 'html', label: 'HTML' },
    { value: 'txt', label: 'Plain text' },
  ],
  onSelect: (value) => {
    picked = value
  },
})
```

Closed, it shows its label and the current option:

![A pane with one line: the label Format, the current option Markdown, and a small down arrow.](https://mintcdn.com/claude-code/EXkwf0kKMewZsyod/images/mods-el-select-light.png?fit=max\&auto=format\&n=EXkwf0kKMewZsyod\&q=85\&s=4e3b18268ffd87d2cad06442e6d661a9)

Open, it lists its options and marks one:

![The picker open, with its three options listed under the label. The second option, HTML, is drawn in inverse video.](https://mintcdn.com/claude-code/EXkwf0kKMewZsyod/images/mods-el-select-moved-light.png?fit=max\&auto=format\&n=EXkwf0kKMewZsyod\&q=85\&s=deb6ce0a49d213235feedaa79ac658c0)

After the user picks an option, the list closes:

![The picker closed again, now showing HTML as the current option.](https://mintcdn.com/claude-code/EXkwf0kKMewZsyod/images/mods-el-select-picked-light.png?fit=max\&auto=format\&n=EXkwf0kKMewZsyod\&q=85\&s=f065ab5bc479868f03088dc736f17097)

## Draw pictures

### `Raster`

A `Raster` is a grid of colored character cells, for a heat map, a sparkline, or a game board. The terminal draws it. This sample uses the `cellsOf` function in the starter module, which packs the cells into the string a `Raster` takes. [Draw a grid of colored cells](/docs/en/plugins/mods/interface#draw-a-grid-of-colored-cells) explains it:

```javascript theme={null}
Raster({
  key: 'grid',
  columns: 3,
  rows: 2,
  cells: cellsOf([
    [['█', 0x2e7d32], ['█', 0xf9a825], ['█', 0xc62828]],
    [['█', 0x2e7d32], ['█', 0x2e7d32], ['█', 0xf9a825]],
  ]),
})
```

![A pane with a small grid of colored blocks, two rows of three: green, amber, and red, then green, green, and amber.](https://mintcdn.com/claude-code/EXkwf0kKMewZsyod/images/mods-el-raster-light.png?fit=max\&auto=format\&n=EXkwf0kKMewZsyod\&q=85\&s=5ed719481d3dd45b568bab696e57bf16)

A `Raster` rounds each color to a smaller palette, so `0x2e7d32` draws as `#337733`.

### `Svg`

An `Svg` draws an SVG document in the Desktop app and the VS Code extension:

```javascript theme={null}
Svg({
  alt: 'Three bars of rising height',
  width: 120,
  height: 60,
  source:
    '<svg xmlns="http://www.w3.org/2000/svg" viewBox="0 0 120 60"><rect x="10" y="40" width="20" height="20" fill="#2e7d32"/><rect x="50" y="25" width="20" height="35" fill="#f9a825"/><rect x="90" y="5" width="20" height="55" fill="#c62828"/></svg>',
})
```

In the terminal, a pane that returns only an `Svg` opens empty. To draw something else there, check [`e.surface`](/docs/en/plugins/mods/interface#pick-where-to-draw) and return a different tree.

### `Image` and `Client`

`Image` draws a PNG or raw pixels in the terminal and the Desktop app. `Client` is a region that a second file of yours draws, for animation and pointer input. The [type declarations](/docs/en/plugins/mods/reference#look-up) list their props.

An `Image` draws as a picture in these terminals:

* kitty 0.28 or later
* Ghostty
* iTerm2 3.5 or later. Drawing in iTerm2 requires Claude Code v2.1.305 or later.

In any other terminal, the user sees the `Image`'s `alt` text, dimmed, in place of the picture. Write `alt` text that stands on its own, because it also shows in these cases, among others:

* **GNU screen**: a session running inside screen, in any terminal.
* **tmux**: a session running inside tmux that misses a [requirement for drawing inside tmux](#draw-an-image-inside-tmux).
* **Background sessions**: every [background session](/docs/en/agent-view), whatever terminal it's attached from.
* **iTerm2 outside fullscreen rendering**: in iTerm2 the picture draws only under [fullscreen rendering](/docs/en/fullscreen), and not while [`CLAUDE_CODE_ALT_SCREEN_FULL_REPAINT`](/docs/en/env-vars) is set to `1`. To see the picture, run `/tui fullscreen` at the Claude Code prompt and leave that variable unset.
* **A file path source in iTerm2, tmux, or the Desktop app**: an `Image` with a path in `source.file` shows the `alt` text. To show the picture there, pass it as base64 in `source.png` or `source.rgba`.

If your mod's users see the dimmed text in a terminal that draws kitty graphics protocol images with Unicode placeholders, they can set [`CLAUDE_CODE_FORCE_TERMINAL_IMAGES`](/docs/en/env-vars) to `1`. They shouldn't set it inside GNU screen, inside tmux older than 3.3, in a tmux popup, or with tmux's `allow-passthrough` off. There they see no picture and a box in place of the `alt` text.

#### Draw an `Image` inside tmux

If an `Image` shows its `alt` text inside tmux, check these requirements along with the [other `alt` text cases](#image-and-client) such as a background session:

* Claude Code v2.1.310 or later
* tmux 3.3 or later
* Claude Code runs in a tmux pane, not a tmux popup
* tmux runs inside kitty 0.28 or later, Ghostty, or iTerm2 3.5 or later
* The tmux options `focus-events` and `allow-passthrough` are `on`. Inside kitty or Ghostty, `allow-passthrough` can also be `all`.
* Inside iTerm2, tmux runs [without `-CC`](/docs/en/fullscreen#use-with-tmux), [fullscreen rendering](/docs/en/fullscreen) is on, and `CLAUDE_CODE_ALT_SCREEN_FULL_REPAINT` is unset.
* Inside iTerm2, the tmux window is no bigger than the iTerm2 window. To check, run `tmux display-message -p '#{window_bigger}'` in that tmux window. If it prints `1`, make the tmux window fit, then restart Claude Code.
* The mod's author passes the picture as `png` or `rgba` bytes, not as a `file` path. If you use a mod you didn't write and the other requirements hold, ask its author to check this one.

For each tmux option that isn't already set as required, run its command in your shell:

```bash theme={null}
tmux set -g allow-passthrough on
tmux set -g focus-events on
```

Then detach from tmux, attach again, and restart Claude Code. Restart it again whenever you attach tmux from a different terminal. To keep both options across tmux server restarts, [add both lines to `~/.tmux.conf`](/docs/en/terminal-config#configure-tmux) too.

## See where a mod can draw

The samples all draw in a pane. A mod can also draw in other places, and call Claude Code to show something for it:

* **Pane and band**: [Pick where to draw](/docs/en/plugins/mods/interface#pick-where-to-draw)
* **Claude Code's own rows, such as the spinner**: [Change what Claude Code already draws](/docs/en/plugins/mods/interface#change-what-claude-code-already-draws)
* **Toast, status line, and log line**: [Show something without starting a turn](/docs/en/plugins/mods/api#show-something-without-starting-a-turn)
* **Question dialog**: [Hold a tool call until the user decides](/docs/en/plugins/mods/events#hold-a-tool-call-until-the-user-decides)

## Next steps

* [Draw in the interface](/docs/en/plugins/mods/interface): build a pane with tabs, step by step
* [Test a drawing](/docs/en/plugins/mods/test#test-a-drawing): press your buttons from a test
* [Elements reference](/docs/en/plugins/mods/reference#elements): border styles and the props the VS Code extension ignores