# Draw in the interface with a mod
Source: https://code.claude.com/docs/en/plugins/mods/interface

Draw panes, a band above the prompt, buttons, and text fields from a Claude Code mod, handle presses and input, and keep state between redraws and sessions.

A mod can draw its own interface in Claude Code and change parts of the interface Claude Code already draws. Each place a mod can draw is called a [render site](/docs/en/plugins/mods/reference#render-sites), such as a pane, the band above the prompt, or the spinner. Claude Code fires the [`ui.render`](#pick-where-to-draw) event each time it's about to draw a render site, and your hook for that event returns what to draw there.

This map shows where a mod can draw in a terminal session:

![Map of a Claude Code terminal session in fullscreen rendering. A mod can add a pane as a sidebar on the right, a toast at the top right of the transcript, a log line in the transcript, a band above the prompt, and a status line under the prompt. A mod can redraw messages, tool call rows, and the spinner. The prompt is Claude Code's own.](https://mintcdn.com/claude-code/gL7ZNMqlDOLl_1GR/images/mods-screen-map.svg?fit=max\&auto=format\&n=gL7ZNMqlDOLl_1GR\&q=85\&s=438ce26d480d03ad19dc153987a97a83)

In a narrower terminal, the pane sits above the prompt instead of beside the transcript.

Build your [first mod](/docs/en/plugins/mods/create) before you start here. Begin with the worked example, which builds a pane with two tabs and a counter, then read the section for each piece you want to change.

> [!NOTE]
>
> To look up one prop or limit, see the [reference](/docs/en/plugins/mods/reference).

## Build a pane with tabs

In this section you build a mod that adds a `/hello-tabs` command, and the command opens a pane. A pane is a sidebar beside the transcript in a wide fullscreen terminal, or a framed region above the prompt otherwise. This pane shows two tabs, and the second tab has a button that adds one to a counter. The count is still there after you restart Claude Code.

The finished mod looks like this. The recording opens the pane, switches to the second tab, presses the button a few times, and returns to the first tab:

<video aria-label="The /hello-tabs command is typed at the Claude Code prompt and a framed pane opens above it, with '1: One' and '2: Two' across the top and the text 'This is the first tab.' The second tab shows an 'Add one' button beside 'Count: 1', and the count rises to 3. The pane then returns to the first tab." />

The tabs are two buttons in a row. The mod keeps track of which one is active and draws that tab's content under the row.

**1. Create the plugin**

A mod is a plugin with a manifest, a `hooks.json` that points to your code, and the code file. [Create a mod](/docs/en/plugins/mods/create#write-a-mod-yourself) explains each one. Create a directory named `hello-tabs` with `.claude-plugin` and `hooks` directories inside it, then save the first two files.

Save the manifest as `hello-tabs/.claude-plugin/plugin.json`:

```json hello-tabs/.claude-plugin/plugin.json theme={null}
{
  "name": "hello-tabs",
  "version": "0.1.0",
  "description": "Opens a pane with two tabs and a counter",
  "author": { "name": "Your Name" }
}
```

Name your entry point in `hello-tabs/hooks/hooks.json`:

```json hello-tabs/hooks/hooks.json theme={null}
{
  "modules": ["./register.js"]
}
```

**2. Write the code**

This list says what each hook does, in the order they appear in the code:

* Adds the `/hello-tabs` command, and loads the count an earlier session saved
* Opens the pane when you run that command
* Draws the pane's content: the row of tabs and the open tab's body

Two module-level variables, `tab` and `count`, hold the pane's state.

Save this as `hello-tabs/hooks/register.js`:

```javascript hello-tabs/hooks/register.js theme={null}
// The pane's id, used to open the pane and to recognize it when drawing
const PANE = 'hello-tabs'

// What the pane shows: which tab is open, and the counter's value
let tab = 'one'
let count = 0

export function register(on) {
  // Runs before your first prompt, and again after a reload
  on('session.start', async ($, e, next) => {
    await $.command.register({ name: 'hello-tabs', description: 'Open the hello-tabs pane' })
    // Load the count an earlier session saved, if there is one
    const saved = await $.store.get('count')
    if (typeof saved === 'number') count = saved
    return next(e)
  })

  // Runs when you type /hello-tabs
  on('command.run', { command: 'hello-tabs' }, async ($) => {
    // Open the pane, give it the keyboard, and let Esc close it
    await $.ui.open({ id: PANE, title: 'Hello tabs', focus: true, closeOnEscape: true })
    // Print nothing in the transcript
    return {}
  })

  // Runs each time Claude Code draws a pane
  on('ui.render', { component: 'Pane' }, async ($, e, next) => {
    // Leave other mods' panes alone
    if (e.requestId !== PANE) return next(e)
    // Get the elements this app can draw
    const { Box, Text, Button } = $.ui.resolve(e)
    // Ask Claude Code to run this hook again
    const redraw = () => $.ui.invalidate('ui.render')

    // One tab: a button that switches to its tab when pressed
    const tabButton = (name, label, hotkey) =>
      Button({
        key: 'tab-' + name,
        label,
        hotkey,
        plain: true,
        // Dim the tab that isn't open
        dimColor: tab !== name,
        onPress: () => {
          tab = name
          redraw()
        },
      })

    // What goes under the tabs, depending on which one is open
    const body =
      tab === 'one'
        ? [Text({ children: ['This is the first tab.'] })]
        : [
            Box({
              flexDirection: 'row',
              columnGap: 2,
              children: [
                Button({
                  key: 'more',
                  label: 'Add one',
                  hotkey: 'a',
                  onPress: async () => {
                    count += 1
                    redraw()
                    // Save the count so it's there after a restart
                    await $.store.set('count', count)
                  },
                }),
                Text({ children: ['Count: ' + count] }),
              ],
            }),
          ]

    // The whole pane: the row of tabs, a blank line, then the body
    return Box({
      flexDirection: 'column',
      children: [
        Box({
          flexDirection: 'row',
          columnGap: 3,
          children: [tabButton('one', 'One', '1'), tabButton('two', 'Two', '2')],
        }),
        Text({ children: [' '] }),
        ...body,
      ],
    })
  })
}
```

Each hook also does something the code doesn't make plain:

* **[`session.start`](/docs/en/plugins/mods/reference#session)** also reads the saved count from [`$.store`](#keep-state), a key-value store that persists between sessions on your machine.
* **[`command.run`](/docs/en/plugins/mods/api#add-a-command)** only tells Claude Code the pane exists. Opening a pane draws nothing by itself: Claude Code then fires `ui.render` to ask what goes in it.
* **`ui.render`** returns the element tree, a `Box` that holds other boxes, text, and buttons, and builds it again from `tab` and `count` each time it runs.

Pressing a button runs its `onPress` callback, which changes a variable and calls `redraw`. Claude Code then runs the `ui.render` hook again, and the hook builds a new tree from the new values. Every interactive drawing uses that render cycle: a callback changes state, and the hook renders again from the new state.

**3. Open the pane**

In your shell, start Claude Code with `claude --plugin-dir ./hello-tabs`. At the Claude Code prompt, run `/hello-tabs`. A pane opens with `1: One` and `2: Two` across the top. Press `2`, then press `a`, the hotkey for **Add one**, a few times. The count rises.

**4. Check that the count was saved**

Press Esc to close the pane, then exit the session. In your shell, start Claude Code again with the same `claude --plugin-dir ./hello-tabs` command, and at the Claude Code prompt run `/hello-tabs`. The count is where you left it.

To clear the count, have the mod call `$.store.delete('count')`. [Keep state](#keep-state) covers how long each kind of value lasts.

## Pick where to draw

To choose the render site a `ui.render` hook draws in, pass a filter, called a [matcher](/docs/en/plugins/mods/events#filter-which-events-a-hook-handles), as the second argument to `on`. `{ component: 'Pane' }` runs the hook only for panes. In the hook, `e.component` names the site, `e.surface` says which app is drawing, and `e.props` holds the site's own data. For a pane, `e.requestId` is the `id` you opened it with.

The pane, the band above the prompt, and the space beside the prompt are empty until a mod fills them.

Select a tab to see what each site is and how to draw in it:

> [tab] Pane
>
> A pane is a sidebar beside the transcript in a wide fullscreen terminal, or a framed region above the prompt otherwise. With several panes open, each gets a tab that shows its title.
>
> A pane appears when your mod calls `$.ui.open` with an `id` you choose, as in `$.ui.open({ id: 'hello-tabs' })`. [Open a pane at the right time](#open-a-pane-at-the-right-time) covers the other fields and when a pane waits for a wider terminal.
>
> To draw in your pane, filter on `{ component: 'Pane' }` and check that `e.requestId` is your `id`.

> [tab] Band above the prompt
>
> The band is a strip directly above the prompt input. Each mod that draws there gets its own row, and the rows stack from the top in the [order mods run in](/docs/en/plugins/mods/events#the-order-mods-run-in).
>
> To draw your mod's row, filter on `{ component: 'AbovePrompt' }` and return a [tree](#build-a-tree-from-elements). To draw nothing, return `next(e)`.
>
> Before v2.1.323, all mods shared one drawing in the band, and your tree replaced what the mods after yours drew. To support those releases too, put the result of `await next(e)` among the children of a [`Box` that stays valid](/docs/en/plugins/mods/troubleshoot#another-mods-band-shows-and-yours-doesnt). On v2.1.323 or later, that child doesn't draw other mods' rows.

> [tab] Beside the prompt
>
> Draw in [`BesidePrompt`](/docs/en/plugins/mods/reference#render-sites) to keep a short status in view beside the prompt, at the bottom right of the terminal. Keep the status within `e.props.maxColumns` columns.
>
> You need Claude Code v2.1.331 or later. In the terminal, you also need [fullscreen rendering](/docs/en/fullscreen), so run `/tui fullscreen` at the Claude Code prompt.
>
> This example shows `busy` or `idle` with a count of tool calls:
>
> ```javascript theme={null}
> let calls = 0
>
> on('tool.call', async ($, e, next) => {
>   calls += 1
>   // Redraw with the new count
>   $.ui.invalidate('ui.render')
>   return next(e)
> })
>
> on('ui.render', { component: 'BesidePrompt' }, async ($, e, next) => {
>   const { Text } = $.ui.resolve(e)
>   const status = (e.props.isWorking ? 'busy ' : 'idle ') + calls
>   // Pass the event on when the status is too wide
>   if (status.length > e.props.maxColumns) return next(e)
>   return Text({ children: [status] })
> })
> ```

A mod can also [place a row of its own in the transcript](#place-a-row-in-the-transcript).

### Change what Claude Code already draws

To change a part Claude Code draws, filter your `ui.render` hook on a render site from this table:

| Site | What it is |
| :- | :- |
| `UserMessage`, `AssistantMessage` | A message in the transcript |
| `ToolUse`, `ToolResult`, `ToolGroup` | A tool call's row, its result, and a collapsed group of calls |
| `CommandOutput` | The row a command printed |
| `AskUserQuestion` | The dialog Claude opens to ask you a question. A `ui.render` hook can't replace it. |
| `Spinner`, `ToolProgress`, `TurnDuration` | Status lines for a turn: the line that animates while Claude works, a running tool's live progress line, and the line that closes a turn |
| `InfoNotice`, `SessionMode`, `PromptHint` | Status lines under the logo, the mode labels in the footer, and the hint line under the prompt |
| `AgentRow` | A subagent's or teammate's row in the agent panel |

`Pane`, `AbovePrompt`, `AskUserQuestion`, `Spinner`, `UserMessage`, `AssistantMessage`, and the tool call sites work in the terminal, the Desktop app, and the VS Code extension. The [render sites table](/docs/en/plugins/mods/reference#render-sites) lists where each of the others is raised. To change the bubbles and font of messages in the Desktop app without a `ui.render` hook, [style the messages with a theme](#style-messages-in-the-desktop-app).

Select a tab to see a hook change a spinner detail, replace the spinner, or leave it alone. The examples read a `calls` variable that another hook counts, as in the [tutorial mod](/docs/en/plugins/mods/create#write-a-mod-yourself).

> [tab] Change a detail
>
> To keep Claude Code's drawing and change one part of it, pass `next` a copy of the event with changed `props`. This hook changes the text after the spinner's word:
>
> ```javascript theme={null}
> on('ui.render', { component: 'Spinner' }, async ($, e, next) => {
>   // Keep Claude Code's spinner, and change the text after its word
>   return next({ ...e, props: { ...e.props, suffix: ' · tool calls: ' + calls + '…' } })
> })
> ```
>
> The spinner keeps its animation and its word, and your text follows the word:
>
> ```text theme={null}
> Thinking · tool calls: 2…
> ```

> [tab] Replace the drawing
>
> To draw something of your own in the site's place, return a tree and don't call `next`. This hook draws one line of text where the spinner would be:
>
> ```javascript theme={null}
> on('ui.render', { component: 'Spinner' }, async ($, e) => {
>   const { Text } = $.ui.resolve(e)
>   // No call to next, so this line is drawn in the spinner's place
>   return Text({ children: ['Claude has made ' + calls + ' tool calls'] })
> })
> ```
>
> While Claude works, your line shows and Claude Code's spinner doesn't:
>
> ```text theme={null}
> Claude has made 2 tool calls
> ```

> [tab] Leave it alone
>
> To leave the site as Claude Code draws it, return `next(e)`. A hook often does that for some events and not others. This hook leaves the spinner alone until there's a call to count:
>
> ```javascript theme={null}
> on('ui.render', { component: 'Spinner' }, async ($, e, next) => {
>   // Nothing to show yet, so pass the event on unchanged
>   if (calls === 0) return next(e)
>   return next({ ...e, props: { ...e.props, suffix: ' · tool calls: ' + calls + '…' } })
> })
> ```
>
> Before the first tool call, the spinner looks the way it does without the mod:
>
> ```text theme={null}
> Thinking…
> ```

At these sites, `next(e)` returns a reference to Claude Code's drawing, `{ type: 'engine', ref }`, unless a mod that runs after yours returned a tree of its own. To change what's in that drawing, pass `next` a copy of the event with different props, as the **Change a detail** tab does. You can return the reference as it is, or place it in a `Box` beside elements of your own:

```javascript theme={null}
on('ui.render', { component: 'Spinner' }, async ($, e, next) => {
  const { Box, Text } = $.ui.resolve(e)
  const theirs = await next(e)
  return Box({ flexDirection: 'column', children: [theirs, Text({ children: ['under the spinner'] })] })
})
```

While Claude works, the spinner animates as before, and `under the spinner` appears below it.

To add to the question dialog, `AskUserQuestion`, return a tree that holds the reference exactly once, with your elements above it. Otherwise, Claude Code draws its own dialog.

### Open a pane at the right time

To open a pane, call `$.ui.open` with an `id` you choose. The `id` is the pane's name: your `ui.render` hook checks for it, and you pass it again to close the pane. If another mod has a pane open with that `id`, the call rejects.

```javascript theme={null}
await $.ui.open({ id: 'hello-tabs', title: 'Hello tabs', focus: true })
```

To close the pane, call `$.ui.close` with the `id` you opened it with:

```javascript theme={null}
await $.ui.close({ id: 'hello-tabs' })
```

Besides `id`, `$.ui.open` takes these optional fields:

| Field | What it does |
| :- | :- |
| `title` | The pane's tab label when more than one pane is open |
| `focus` | Requests [keyboard focus](#know-which-keys-your-mod-can-receive) |
| `closeOnEscape` | Makes Esc close the pane |
| `holdToasts` | In the terminal, holds toasts while this pane is the one showing. See [Hold toasts behind a dialog](#hold-toasts-behind-a-dialog). |
| `rows` | The height to ask for when the pane sits above the prompt. The default is a third of the space. |
| `columns` | The width to ask for when the pane sits beside the transcript, at most 45% of the terminal's width. Once the user has resized a pane beside the transcript, in this session or an earlier one, panes open there at the width they set instead. The same 45% limit applies to that width. |
| `placement` | To ask for the whole terminal and [keyboard focus](#know-which-keys-your-mod-can-receive) in [fullscreen rendering](/docs/en/fullscreen), set it to `'full'`. The `'full'` value requires Claude Code v2.1.334 or later and a call made in response to the user's command, prompt, or button press. |

The [VS Code extension](#draw-in-the-vs-code-extension) ignores `rows` and `columns` and sizes the pane itself.

`focus`, `closeOnEscape`, and `holdToasts` are optional and accept only `true`. To leave one off, omit it. Passing `false` throws an error such as `ui.open: focus is true or left out`. To set one of them conditionally, add the field only when the condition holds. This call asks for keyboard focus only when `items` isn't empty:

```javascript theme={null}
const pane = { id: 'hello-tabs', title: 'Hello tabs' }
await $.ui.open(items.length > 0 ? { ...pane, focus: true } : pane)
```

To let a command open the pane while Claude is working, add `immediate: true` when you [register the command](/docs/en/plugins/mods/api#add-a-command). Without it, a command typed during a turn waits for the turn to end.

#### Hold toasts behind a dialog

Pass `holdToasts: true` to `$.ui.open` when the pane is a dialog the user answers and leaves, so toasts don't appear while they decide. In the terminal, the hold lasts while that pane is the one showing, and a toast raised in that time waits until the hold ends.

Claude Code holds other mods' toasts and its own short-lived notifications as well as the ones your mod raises with [`$.ui.toast`](/docs/en/plugins/mods/api#show-something-without-starting-a-turn). Leave the field off a pane that stays open, so the user keeps seeing them.

#### When a pane waits for a wider terminal

A pane your mod opens without being asked doesn't appear in a narrow terminal, so it can't take over a small screen. Whether it appears depends on what opened it:

* **Opened by something the user did**, such as a command they ran or a button they pressed, the pane appears at any width
* **Opened by your mod acting by itself**, such as from a timer or a [`turn.start`](/docs/en/plugins/mods/events#follow-a-turn) hook, the pane appears only in a terminal at least 144 columns wide. After the user has opened that pane once themselves, 110 columns is enough.

When the pane appears, `$.ui.open` resolves to `{ isPlaced: true }`. When the pane is waiting, `isPlaced` is `false` and `reason` is a string that says why. A waiting pane appears when the user opens it or widens the terminal. To say something is available without opening a pane, call `$.ui.toast('Your message')`, which shows a toast notification.

### Draw in the VS Code extension

In the VS Code extension, what a mod draws appears in the chat panel with extension version 2.1.299 or later. A session that [doesn't fetch feature flags](/docs/en/env-vars#features-that-need-feature-flag-fetching), such as one on Amazon Bedrock, needs 2.1.304 or later. In a `ui.render` hook for the panel, `e.surface` is `vscode`. To check what the panel draws, see the [render sites](/docs/en/plugins/mods/reference#render-sites) and [elements](#build-a-tree-from-elements) tables and the [props it ignores](/docs/en/plugins/mods/reference#vs-code-ignored-props).

To make a mod work in the panel as well as the terminal, account for these differences:

* **Panes**: in a panel 800 pixels or wider, panes dock beside the conversation, `e.props.placement` is `'dock'`, and `e.viewport.isFullscreen` is `true`. In a narrower panel, panes draw above the prompt box, `placement` is `'inline'`, and a pane shows 12 rows before it scrolls.
* **Toasts and status lines**: these sit in one stack directly above the prompt box, together with the panes when the panel is narrow, with one status line per mod. The stack is hidden while a permission request or a dialog shows.
* **Labels**: the panel frames what a mod draws or rewrites and labels it with the plugin's name, as in **From the token-chart plugin** or **Edited by the token-chart plugin**.
* **Keyboard**: buttons have no hotkeys, so the user clicks a button or presses Enter on it once it has focus.
* **Keyboard focus**: the panel grants a pane's `focus: true` request only when the panel has focus, Claude is idle with no question waiting, and the prompt box is empty.
* **The question dialog**: at `AskUserQuestion`, the panel keeps its own question card and draws your elements above it. Props you pass to `next` don't change the card.
* **Prompt suggestions**: `$.prompt.suggest` resolves with `isShown: false` and shows nothing, because the panel keeps the prompt box's dim suggestion text for Claude's own suggestions.
* **Text limits**: the panel cuts a status line at 200 characters or two rows, and a toast at 500 characters.

### Place a row in the transcript

A row is a line your mod adds to the transcript in the terminal, after the latest message. It stays at that spot as the conversation goes on, and Claude doesn't see it. `$.ui.place` requires Claude Code v2.1.314 or later.

**1. Place the row**

Call `$.ui.place` with an `id`. The `id` is a name you make up for the row, such as `build-status`. It can be 1 to 64 letters, digits, `_`, or `-`, and each row your mod has in the transcript needs its own.

**2. Draw the row**

Draw the row at the [`Placed`](/docs/en/plugins/mods/reference#render-sites) render site.

This example adds a `/build-status` command. When the user runs the command, the mod adds a row that shows `Build: passing`. The text is fixed to keep the example short, so a real mod would draw its own result:

```javascript theme={null}
export function register(on) {
  on('session.start', async ($, e, next) => {
    await $.command.register({ name: 'build-status', description: 'Show the build status' })
    return next(e)
  })

  on('command.run', { command: 'build-status' }, async ($) => {
    const placed = await $.ui.place({ id: 'build-status' })
    // Where nothing draws the row, reply with text instead
    return placed.isPlaced ? {} : { text: 'Build: passing' }
  })

  on('ui.render', { component: 'Placed' }, async ($, e, next) => {
    // This hook runs for every mod's rows, and another mod can use the same id
    if (e.props.plugin !== $.plugin.name || e.props.id !== 'build-status') return next(e)
    const { Text } = $.ui.resolve(e)
    return Text({ children: ['Build: passing'] })
  })
}
```

To try the example, put this code in a [mod](/docs/en/plugins/mods/create). In a terminal session, run `/build-status` at the Claude Code prompt. `Build: passing` appears as a row at the end of the transcript.

The call doesn't always show a row, and a row can go away later, so handle these cases in your mod:

* **The result**: `{ isPlaced: true, requestId }` when the terminal draws the row. Otherwise `isPlaced` is `false` and `reason` says why, as in `no attached surface draws placed rows yet`. One reason is the [limit on rows](/docs/en/plugins/mods/reference#limits) a mod can have at one time.
* **A second call with the same `id`**: while the first row is still in the transcript, the call adds no row and resolves with that row's `requestId`. To change what the row shows, [redraw the row](#redraw-when-something-changes).
* **When the row goes away**: when the conversation ends, when the user rewinds past the row, or, outside [fullscreen rendering](/docs/en/fullscreen), when the conversation is compacted. `--resume` doesn't bring the row back. To show the row again, call `$.ui.place` again.

### Put a backdrop behind the conversation

> [!NOTE]
>
> `$.theme.set` and `$.theme.clear` replace `$.ui.backdrop`, which Claude Code v2.1.319 removed. Change `$.ui.backdrop({ id: 'your-backdrop' })` to a `$.theme.set` call like the one in this section's example, and `$.ui.backdrop(undefined)` to `$.theme.clear()`, which removes any mod's backdrop.

To put a backdrop behind the conversation in the Desktop app's Code tab, call [`$.theme.set`](/docs/en/plugins/mods/reference#mods-api-methods) with a `backdrop`, then draw the backdrop at the [`Backdrop`](/docs/en/plugins/mods/reference#render-sites) render site. To take the backdrop off, call `$.theme.clear()`. The terminal doesn't draw backdrops. `$.theme.set` and `$.theme.clear` require Claude Code v2.1.319 or later.

This example requires Claude Code v2.1.323 or later, so [check your version](/docs/en/plugins/mods/overview#turn-mods-on-or-off) first. The mod sets a backdrop when the session starts, draws the backdrop, and adds a `/plain` command that takes the backdrop off:

```javascript theme={null}
export function register(on) {
  // Neither a reload of this mod nor --resume keeps the backdrop, so set it here
  on('session.start', async ($, e, next) => {
    await $.theme.set({ backdrop: { scene: 'night-sky' }, overrideColorScheme: 'dark' })
    await $.command.register({ name: 'plain', description: 'Take the backdrop off' })
    return next(e)
  })

  on('ui.render', { component: 'Backdrop' }, async ($, e, next) => {
    // This hook runs for every mod's backdrop, and another mod can use the same scene
    if (e.props.plugin !== $.plugin.name || e.props.scene !== 'night-sky') return next(e)
    const { Box, Text } = $.ui.resolve(e)
    return Box({ backgroundColor: 'blue', children: [Text({ children: ['Night sky'] })] })
  })

  on('command.run', { command: 'plain' }, async ($) => {
    const cleared = await $.theme.clear()
    return { text: cleared.reason }
  })
}
```

> [!NOTE]
>
> Before v2.1.323, write `id` in place of `scene` in the `$.theme.set` call and in `e.props`, and move `overrideColorScheme` into `backdrop` as `colorScheme`.

To try the example, put this code in a [mod](/docs/en/plugins/mods/create#write-a-mod-yourself) saved [under `~/.claude/skills/`](/docs/en/plugins/create#scaffold-a-plugin-that-loads-every-session) and start a new local session in the Desktop app's Code tab. To take the backdrop off, run `/plain` at the Claude Code prompt. The transcript shows `the theme is cleared` after the mod's name, as in `night-sky: the theme is cleared` for a mod named `night-sky`.

Check what `backdrop` takes, what the call's result tells you, and what other mods can change:

* **The `backdrop` fields**: `scene` is a [name](/docs/en/plugins/mods/reference#limits) you choose for a backdrop your hook draws. For the other fields and `overrideColorScheme`, see [the types for your build](/docs/en/plugins/mods/create#get-the-types-for-your-build).
* **Whether the backdrop is drawn**: `$.theme.set` resolves with `isDrawn: true` when an app connected to the session says it draws backdrops. Otherwise `isDrawn` is `false` and `reason` says why.
* **One theme for each session**: a mod that calls `$.theme.set` replaces the session's backdrop, [colors](#change-the-colors-of-the-desktop-app), [message style](#style-messages-in-the-desktop-app), and [sound](#add-sound-to-a-theme), and a mod that calls `$.theme.clear()` removes them, whichever mod set them. Call `$.theme.clear()` only when the user asks for it.

If a backdrop you draw with an [`Svg`](/docs/en/plugins/mods/reference#elements) element is blank in the Desktop app, check its markup against the [backdrop `Svg` limits](/docs/en/plugins/mods/reference#limits).

### Animate a backdrop with a shader

To make a [backdrop](#put-a-backdrop-behind-the-conversation) that moves and follows the user's pointer in the Desktop app's Code tab, wrap an `Svg` in a [`Shader`](/docs/en/plugins/mods/reference#elements) element. The element names a shader file, which is code that computes each pixel's color on the GPU. The app draws the result over the `Svg`. `Shader` requires Claude Code v2.1.326 or later in the Code tab, so [check the version there](/docs/en/desktop#claude-code-version-in-the-code-tab) first.

These steps create a mod named `glow`. It draws a light under the pointer, and a click on the backdrop changes the color of the light.

**1. Save the manifest and hooks.json**

From [Write a mod yourself](/docs/en/plugins/mods/create#write-a-mod-yourself), save `.claude-plugin/plugin.json` and `hooks/hooks.json` in `~/.claude/skills/glow/`, and change `first-mod` to `glow` in both files. A mod [under `~/.claude/skills/`](/docs/en/plugins/create#scaffold-a-plugin-that-loads-every-session) loads when you start a session.

**2. Write the shader**

Save this file as `~/.claude/skills/glow/hooks/glow.ts`. Claude Code provides the `claude-code/shader` module it imports.

The shader draws a light around the pointer, blue when `warm` is `0` and orange when it's `1`:

```typescript glow/hooks/glow.ts theme={null}
import {
  length, max, min, mix, picture, pointers, shader, smoothstep, values, vec2, vec3, vec4,
} from 'claude-code/shader'

// Declare each number the mod sets through the Shader's values, with its range
const { warm } = values({ warm: [0, 1] })

// This function runs once for every pixel and returns that pixel's color
const glow = picture(pixel => {
  let light = 0
  // The loop sees the mouse, each finger, and for one second each pointer that lifted
  // A mouse that rests for half a second counts as lifted
  for (const pointer of pointers) {
    // Subtracting two positions subtracts their x and their y, in points
    // The result is typed as a plain number, so vec2() marks it as a position again
    const near = smoothstep(200, 0, length(vec2(pixel.point - pointer.at)))
    // A pointer fades in over a quarter second, then out as gone counts from 0 to 1
    const fade = min(pointer.age * 4, 1) * (1 - pointer.gone)
    light = max(light, near * near * fade)
  }
  const color = mix(vec3(0.25, 0.55, 1), vec3(1, 0.45, 0), warm)
  const alpha = 0.7 * light
  // The color is premultiplied: red, green and blue are multiplied by alpha
  return vec4(color * alpha, alpha)
})

// A shader runs its passes in order, and this one has a single pass
export default shader({ passes: [glow] })
```

**3. Draw the backdrop**

Save this file as `~/.claude/skills/glow/hooks/register.js`. The mod sets the theme when a session starts, and draws a `Shader` with one `Svg` child.

The mod's [`ui.pointer`](/docs/en/plugins/mods/reference#interface) hook runs after a click, flips `warm`, and asks for a redraw:

```javascript glow/hooks/register.js theme={null}
const STILL =
  '<svg xmlns="http://www.w3.org/2000/svg"' +
  ' viewBox="0 0 1 1" preserveAspectRatio="none">' +
  '<rect width="1" height="1" fill="#1a3a9c"/>' +
  '</svg>'

let warm = 0

export function register(on) {
  on('session.start', async ($, e, next) => {
    // The scene is a name you choose for the backdrop your hook draws
    await $.theme.set({ backdrop: { scene: 'glow' }, overrideColorScheme: 'dark' })
    return next(e)
  })

  on('ui.render', { component: 'Backdrop' }, async ($, e, next) => {
    // This hook runs for every mod's backdrop, so pass on the others
    if (e.props.plugin !== $.plugin.name || e.props.scene !== 'glow') return next(e)
    const { Shader, Svg } = $.ui.resolve(e)
    // module must be a string literal, relative to this file
    return Shader({
      module: './glow.ts',
      values: { warm },
      children: [Svg({ source: STILL, alt: 'A dark blue background' })],
    })
  })

  on('ui.pointer', async ($, e, next) => {
    warm = 1 - warm
    $.ui.invalidate('ui.render')
    return next(e)
  })
}
```

**4. Check the shader**

This step is optional and needs [the CLI](/docs/en/quickstart), which has its own version number. Go to `~/.claude/skills/` in your shell, run `claude plugin validate ./glow`, and look for `shader hooks/glow.ts: runs on any GPU` in the output. If the output names a line in `glow.ts` as an error, fix that line.

A CLI older than v2.1.326 reports `"ui.pointer" is not an event`. If yours does, [update it](/docs/en/setup#update-claude-code) and run the command again.

**5. Try the backdrop**

Start a new local session in the Code tab by sending a message. The background turns dark blue. If it doesn't, turn off any other mod that sets a theme and start a new session, because a session has [one theme](#put-a-backdrop-behind-the-conversation). If the background still doesn't change, [find out why the mod does nothing](/docs/en/plugins/mods/troubleshoot#find-out-why-a-mod-does-nothing).

Move the pointer. A blue light follows it, and fades when you stop. If no light appears, see [Fix a backdrop that shows only the `Svg`](#fix-a-backdrop-that-shows-only-the-svg).

Click the empty space beside the conversation, then move the pointer again. The light is now orange. If it's still blue, answer any permission prompt or question from Claude, then click once away from messages and buttons, without holding or dragging, and move the pointer.

While you move the pointer, compare the orange light with this one:

![A conversation in the Code tab on a blue backdrop that is darker behind the messages, with an orange light around the pointer in the empty space on the left.](https://mintcdn.com/claude-code/dPifexZooABIGKLL/images/mods-glow-orange.png?fit=max\&auto=format\&n=dPifexZooABIGKLL\&q=85\&s=94a1bfd2d6c7c11826996b6762c26557)

To try a change, save `glow.ts` or `register.js`, and the mod reloads in the running session. If the change doesn't show within a few seconds, send a message to load it. To turn the mod off, move `glow` out of `~/.claude/skills/` and start a new session.

Follow these rules for pointer input, the shader, and the `Svg` when you build on the example:

* **Clicks**: your mod gets `ui.pointer` when it has set the theme and the user clicks a part of the backdrop that the app doesn't cover. The app sends two clicks a second at most and drops the rest. To draw a press effect without changing your mod's state, use `pointer.down * (1 - pointer.gone)` in the shader, which is `1` during a press and then fades.
* **Click position**: `e.x` and `e.y` run from `0` to `1`, starting at the backdrop's top left. In the shader, `pixel.uv` has the same scale and starts at the bottom left. To draw at the click, send `e.x` and `1 - e.y` through `values`.
* **Movement**: read pointer movement from `pointers` in the shader, because moving the pointer doesn't fire `ui.pointer`. For motion over time, import `time`, the seconds since the shader started.
* **Presses**: to time an effect from a press, check every pointer in the loop for `down` at `1` and read its `age`, the seconds since the press. A press arrives as a new pointer, so it isn't always first in `pointers`.
* **`values`**: declare up to eight numbers in the shader file, and set them with the `values` prop. When your mod's state changes, call `$.ui.invalidate('ui.render')` to send the new numbers.
* **The shader file**: write a subset of TypeScript without `while` loops, recursion, or imports from other files. For the full rules and the functions you can call, [get the type definitions with the CLI](/docs/en/plugins/mods/create#get-the-types-for-your-build) and search them for `claude-code/shader`.
* **The `Svg`**: draw it as a finished picture, because users see it alone when the shader can't run.

#### Fix a backdrop that shows only the `Svg`

Check reduced motion first, because it keeps any shader from running, then these other causes:

* **Reduced motion is on**: if you don't need reduced motion, turn it off in your system settings and set **Motion** to **System** in the Desktop app's **Settings > General**.
* **The shader file breaks a rule**: in your shell, run `claude plugin validate` on the mod's directory and fix the line the output names.
* **The shader is too heavy for the GPU**: if `claude plugin validate` prints `needs a fast GPU`, simplify the shader until the output says `runs on any GPU`. Start with the lines the output ranks as costing the most.
* **The `Svg` holds content that blocks shaders**: replace the `Svg` source with `STILL` from the [`glow` example](#animate-a-backdrop-with-a-shader). If the shader then runs, restore your source without the content that blocks it, such as a lighting filter or `feTile`.
* **A shader from any mod ran and then stopped**: after the app stops a shader for flashing or running too slowly, it starts no shader for up to five minutes. Keep large changes in brightness or color under three a second, or simplify a slow shader. Then wait five minutes and start a new session.

### Change the colors of the Desktop app

To change the colors of the Desktop app's Code tab with a mod, [ask Claude for one](#ask-claude-for-a-colors-mod) or [write one yourself](#write-a-colors-mod-yourself). Both ways require Claude Code v2.1.324 or later in the Code tab, so [check the version there](/docs/en/desktop#claude-code-version-in-the-code-tab) first. Claude Code in the terminal keeps its own colors.

#### Ask Claude for a colors mod

**1. Describe the colors**

Start a local session in the Code tab and tell Claude which colors you want. For example, enter `make a mod that makes the app cream in light mode and dark brown in dark mode`. Claude writes the mod's files.

**2. Approve the mod**

Answer the questions Claude Code asks about the mod's files and hot reloading. For what each answer does, see [Ask Claude for a mod](/docs/en/plugins/mods/create#ask-claude-for-a-mod).

**3. Check the colors**

The Code tab changes color when the mod loads. To adjust a color, tell Claude what to change. If nothing changes, see [Fix missing mod colors](#fix-missing-mod-colors-in-the-desktop-app).

#### Write a colors mod yourself

`makeColors` is a function that builds a theme from a few hex colors. These steps create a mod named `paper` that uses it.

**1. Have Claude copy makeColors**

Start a local session in the Code tab, and enter `copy make-colors.js and make-colors.d.ts from your plugin-authoring skill into ~/.claude/skills/paper/hooks/`. Check that both files are in that directory.

**2. Save the manifest and hooks.json**

From [Write a mod yourself](/docs/en/plugins/mods/create#write-a-mod-yourself), save `.claude-plugin/plugin.json` and `hooks/hooks.json` in `~/.claude/skills/paper/`, and change `first-mod` to `paper` in both files. A mod [under `~/.claude/skills/`](/docs/en/plugins/create#scaffold-a-plugin-that-loads-every-session) loads when you start a session.

**3. Write the code**

Save this file as `~/.claude/skills/paper/hooks/register.js`. When a session starts, the code calls `$.theme.set` with the colors for light mode and dark mode:

```javascript theme={null}
import { makeColors } from './make-colors.js'

const { theme } = makeColors({
  label: 'Paper',
  // surface-0 is the background, text-primary is the main text, and text-muted is the faint text
  light: {
    gray: { anchors: { 'surface-0': '#efe6d3', 'text-primary': '#2a241d', 'text-muted': '#6a5f50' } },
  },
  dark: {
    gray: { anchors: { 'surface-0': '#1f1a15', 'text-primary': '#f0e7d7', 'text-muted': '#aca08d' } },
  },
})

export function register(on) {
  on('session.start', async ($, e, next) => {
    await $.theme.set({ colors: theme })
    return next(e)
  })
}
```

To use your own colors, replace the hex values with other six-digit hex colors.

**4. Check the colors**

Start a new local session in the Code tab. With the example's values, the background is cream in light mode and dark brown in dark mode. If nothing changes, see [Fix missing mod colors](#fix-missing-mod-colors-in-the-desktop-app).

#### Color the title bar of a session window

To tint the title bar of a session [in its own window](/docs/en/desktop#work-in-parallel-with-sessions), add a six-digit hex color named `bg-title-bar` to the light and dark colors that [`makeColors`](#write-a-colors-mod-yourself) returns. This requires [Claude Desktop v19.28495.1 or later](/docs/en/desktop#check-your-version). With a [third-party provider](/docs/en/third-party-integrations), the title bar color requires v19.56994.1 or later.

This example tints the title bar blue in the `paper` mod from [Write a colors mod yourself](#write-a-colors-mod-yourself). In that mod's `register.js`, add these lines right after the `makeColors` call:

```javascript theme={null}
Object.assign(theme.inputs.light, { 'bg-title-bar': '#1d5fd1' })
Object.assign(theme.inputs.dark, { 'bg-title-bar': '#7fb0ff' })
```

Start a new local session, then open it in its own window. The title bar is a faint blue, because the app uses only a little of the color. If it stays gray, see [Fix missing mod colors](#fix-missing-mod-colors-in-the-desktop-app).

To override the mod's tint, choose a color or no color with the **Window options** button in the window's title bar.

### Fix missing mod colors in the Desktop app

If you use a [third-party provider](/docs/en/third-party-integrations) instead of a Claude account in [Claude Desktop v5.11492.5 or earlier](/docs/en/desktop#check-your-version), the Code tab keeps its own colors, so skip these checks. Otherwise, if a mod's colors don't appear in the Code tab, or if they disappear, check for these causes:

* **Old version**: [update the Desktop app](/docs/en/desktop#claude-code-version-in-the-code-tab), restart it, and start a new local session in the Code tab. If Claude wrote the mod, ask for it again there.
* **Mod not loaded**: if Claude wrote the mod, see when it loads in [Ask Claude for a mod](/docs/en/plugins/mods/create#ask-claude-for-a-mod). If you wrote it, compare your files and their paths with [Write a colors mod yourself](#write-a-colors-mod-yourself).
* **Refused theme**: ask Claude to run the mod's [`makeColors`](#write-a-colors-mod-yourself) call. If the call throws an error, or its `problems` list has an entry that starts `Desktop won't paint this theme`, have Claude fix the theme. If you installed the mod, send what Claude finds to its author.
* **Another `$.theme` call**: when any mod in the session calls `$.theme.set` or `$.theme.clear()`, the colors, [backdrop](#put-a-backdrop-behind-the-conversation), [message style](#style-messages-in-the-desktop-app), and [sound](#add-sound-to-a-theme) from an earlier call disappear. In your own mod, pass every part of the theme in the same `$.theme.set` call. Use one mod at a time that sets a theme.

### Remove mod colors from the Desktop app

To take a mod's colors off the Code tab, turn off the mod first. A mod that's still on can set its colors again.

**1. Turn off the mod**

* **Claude wrote the mod**: move its directory out of the [mods folder](/docs/en/plugins/mods/create#ask-claude-for-a-mod) of the session where Claude wrote it.
* **You put the mod under `~/.claude/skills/`**: move its directory, such as `~/.claude/skills/paper/`, to a place outside `~/.claude/skills/`.
* **You installed the mod**: in the Desktop app, [disable or uninstall its plugin](/docs/en/desktop#install-plugins) from **Manage plugins**. If you don't see **Manage plugins** and you have [the CLI](/docs/en/quickstart), you can [disable or uninstall a marketplace plugin from your shell](/docs/en/plugins/install#manage-plugins-from-your-shell).

**2. Start a new session**

Start a new local session in the Code tab.

**3. Remove colors that stay**

If the colors are still there, open **Settings** from the Code tab, and search there for `code appearance`. Open the result, and select **Remove colors**.

### Style messages in the Desktop app

To give messages in the Desktop app's Code tab their own bubbles, font, and text size, write a mod that calls `$.theme.set` with a `style` object. This requires Claude Code v2.1.329 or later in the Code tab, so [check the version there](/docs/en/desktop#claude-code-version-in-the-code-tab) first. The terminal, the VS Code extension, and the mobile app show messages without the style.

This mod sets a serif font for messages and puts each message in a rounded bubble. If `$.theme.set` rejects the style, the mod writes the error to the transcript:

```javascript theme={null}
const style = {
  Text: { fontFamily: ['serif'], fontSize: 15, lineHeight: 22 },
  // The corners run top left, top right, bottom right, bottom left
  UserMessage: { backgroundColor: '#1d5fd1', color: '#ffffff', radius: [18, 18, 4, 18], padding: 12 },
  AssistantMessage: { backgroundColor: '#e9e9ec', color: '#1c1c1f', radius: [18, 18, 18, 4], padding: 12 },
}

export function register(on) {
  on('session.start', async ($, e, next) => {
    try {
      await $.theme.set({ style })
    } catch (error) {
      $.ui.log(error.message)
    }
    return next(e)
  })
}
```

To try the example:

**1. Save the mod**

Save the code as `~/.claude/skills/bubbles/hooks/register.js`. From [Write a mod yourself](/docs/en/plugins/mods/create#write-a-mod-yourself), save `.claude-plugin/plugin.json` and `hooks/hooks.json` in `~/.claude/skills/bubbles/`, and change `first-mod` to `bubbles` in both files.

**2. Turn off other theme mods**

[Turn off any other mod](#remove-mod-colors-from-the-desktop-app) that calls `$.theme.set`, because each call replaces the whole theme. To use a style and colors together, see [Combine a style with colors or a backdrop](#combine-a-style-with-colors-or-a-backdrop).

**3. Check the style**

Start a new local session in the Code tab and send a message. Your message appears in a blue bubble and Claude's reply in a light gray one, both in a serif font. If nothing changes, see [Fix a missing message style](#fix-a-missing-message-style-in-the-desktop-app).

To take the style off, move `~/.claude/skills/bubbles/` out of `~/.claude/skills/` and start a new session.

#### Combine a style with colors or a backdrop

To use a message style with [colors](#write-a-colors-mod-yourself) or a [backdrop](#put-a-backdrop-behind-the-conversation), pass them all in one call from one mod, as in `$.theme.set({ colors: theme, style })`. Claude Code versions before v2.1.329 reject a call that includes `style` or [`sound`](#add-sound-to-a-theme). To keep your colors and backdrop on those versions, catch the error, log it, and repeat the call without `style` and `sound`.

#### Choose which parts of the conversation to style

Each key in the `style` object you pass to `$.theme.set` names a part of the conversation.

| Key | What it styles | What you can set |
| :- | :- | :- |
| `Text` | The words of your messages and Claude's replies, where `UserMessage` or `AssistantMessage` doesn't set the same property | Text properties |
| `Heading` | Headings in Claude's replies, which otherwise use the reply's font | Text properties |
| `UserMessage` | Your messages | Text properties, box properties, and `rotate` |
| `AssistantMessage` | Each block of text in Claude's replies | Text properties, box properties, and `rotate` |
| `ToolUse` | A tool call's row | `color`, `fontFamily`, and box properties |

Other parts keep the app's look, such as permission prompts, the questions Claude asks in a dialog, code blocks, and the prompt box.

These labels show where each key applies in a conversation styled by the [`bubbles` example](#style-messages-in-the-desktop-app), which sets `Text`, `UserMessage`, and `AssistantMessage`:

![A conversation in the Code tab with labels that point at its parts: UserMessage at a blue bubble, AssistantMessage at two light gray bubbles, ToolUse at a Read row, Heading at a heading, and Text at the words in both kinds of bubble.](https://mintcdn.com/claude-code/dPifexZooABIGKLL/images/mods-message-style-parts-light.png?fit=max\&auto=format\&n=dPifexZooABIGKLL\&q=85\&s=60af8bc72b3b56592bb57cf99e141f13)

Write sizes as numbers of points, such as `lineHeight: 22`. For the format and range of every value, see `ThemeStyle` in [the types for your build](/docs/en/plugins/mods/create#get-the-types-for-your-build).

* **Text properties**: `color`, `fontFamily`, `fontSize`, `fontWeight`, `italic`, `letterSpacing`, and `lineHeight`. Write `fontFamily` as a one-item list, such as `['serif']`. The item must be `sans`, `serif`, `mono`, `cursive`, or `code`, and `$.theme.set` rejects any other value. Use `code` for the app's code font.
* **Box properties**: `backgroundColor`, `radius`, `borderColor`, `borderWidth`, `shadow`, `fill`, and padding such as `padding` or `paddingTop`. Write a shadow as `{ x: 0, y: 2, blur: 8, color: 'rgba(0, 0, 0, 0.15)' }`. Use `fill` to draw a gradient or a vector drawing behind the text, as in `{ gradient: { stops: ['#dbe8ff', '#c4d6f5'] } }`.
* **`rotate`**: the number of degrees to tilt a message, from `-3` to `3`

To vary the bubbles, set `UserMessage` or `AssistantMessage` to a list of up to four objects. Each message gets one of the objects, in no set order, and keeps it.

#### Set message colors for light mode and dark mode

To give messages different colors in light mode and dark mode, add these message colors to `inputs.light` and `inputs.dark` in the theme that [`makeColors`](#write-a-colors-mod-yourself) returns:

* **Your messages**: `bg-user-message` for the bubble and `text-user-message` for the text
* **Claude's replies**: `bg-assistant-message` for the bubble and `text-assistant-message` for the text

Before you add them to a mod that passes `style`, remove `color` and `backgroundColor` from the matching `UserMessage` or `AssistantMessage`, because those properties take precedence over message colors.

This example colors your messages in the `paper` mod from [Write a colors mod yourself](#write-a-colors-mod-yourself). In that mod's `register.js`, add these lines between the `makeColors` call and the `register` function:

```javascript theme={null}
Object.assign(theme.inputs.light, { 'bg-user-message': '#d9c4a0', 'text-user-message': '#2a241d' })
Object.assign(theme.inputs.dark, { 'bg-user-message': '#4a3a2b', 'text-user-message': '#f0e7d7' })
```

Put `paper` under `~/.claude/skills/`, and move other theme mods, such as `bubbles`, out of that directory. Start a new local session and send a message. Your bubble is tan in light mode and brown in dark mode. If it isn't, see [Fix missing mod colors](#fix-missing-mod-colors-in-the-desktop-app) and [Fix a missing message style](#fix-a-missing-message-style-in-the-desktop-app).

#### Fix a missing message style in the Desktop app

If all or part of a message style doesn't appear in the Code tab, check for these causes:

* **Mod not loaded**: [find out why the mod does nothing](/docs/en/plugins/mods/troubleshoot#find-out-why-a-mod-does-nothing)
* **Rejected call**: catch the error from `$.theme.set` and write it to the transcript, as the [example](#style-messages-in-the-desktop-app) does. If the error includes `theme.set does not know the attribute "style"`, [update Claude Code](/docs/en/plugins/mods/overview#turn-mods-on-or-off) in the app that shows the error. If it names a property, as in `style.Text.fontSize is a number of points, 11 to 28`, change that property's value.
* **Another `$.theme` call**: if any mod in the session calls `$.theme.clear()`, or calls `$.theme.set` without your `style`, the style disappears. In your own mod, [pass the whole theme in one call](#combine-a-style-with-colors-or-a-backdrop). Turn off any other mod that sets a theme.
* **Low contrast**: when text has less than 3:1 contrast with its background, that message, heading, or tool row shows in the app's own colors. `$.theme.set` reports no error. Pick colors that are further apart, and check both light mode and dark mode.
* **Backdrop**: over a [backdrop](#put-a-backdrop-behind-the-conversation), a text color shows only on a background that's solid or nearly solid. Set a solid `backgroundColor` on `UserMessage`, `AssistantMessage`, and `ToolUse` wherever you color their text, including through `Text` or `Heading`.
* **Accessibility settings**: with higher contrast turned on in the app or the operating system, messages show without the style. With an accessibility font such as OpenDyslexic, messages keep that font. To see the whole style, turn these settings off.
* **Open prompt**: a new style waits while a permission prompt or a question from Claude is on screen. Answer it to see the style.

### Add sound to a theme

To give your theme background sound and short sounds for events in the Desktop app's Code tab, pass `sound` to [`$.theme.set`](/docs/en/plugins/mods/reference#mods-api-methods). `sound` requires Claude Code v2.1.329 or later in the Code tab, so [check the version there](/docs/en/desktop#claude-code-version-in-the-code-tab) first. The terminal, the VS Code extension, and the mobile app play no theme sound.

You describe each sound as layers of tones and noise, with no audio file, and the Desktop app makes the audio.

This mod sets dark mode, plays soft noise in the background, and plays three bell notes when Claude finishes a turn:

```javascript theme={null}
// The rest of the theme, which still works without sound
const look = { overrideColorScheme: 'dark' }

const sound = {
  ambience: {
    // A layer with drone: true plays without a break
    // A layer with scatter plays now and then
    // gain is how loud a layer is, from 0 to 1
    layers: [{ wave: 'brown', drone: true, gain: 0.2 }],
  },
  cues: {
    done: {
      // step is the seconds from one note to the next
      layers: [{ wave: 'bell', notes: ['C5', 'E5', 'G5'], step: 0.15, gain: 0.3 }],
    },
  },
}

export function register(on) {
  on('session.start', async ($, e, next) => {
    try {
      await $.theme.set({ ...look, sound })
    } catch (error) {
      // A refused call sets nothing, so set the theme again without sound
      $.ui.log(error.message)
      await $.theme.set(look)
    }
    return next(e)
  })
}
```

For the other waves, fields, and ranges, see `ThemeSound` in [the types for your build](/docs/en/plugins/mods/create#get-the-types-for-your-build). To hear the example:

**1. Start a session**

Put the code in a [mod](/docs/en/plugins/mods/create#write-a-mod-yourself), and save the mod's directory [under `~/.claude/skills/`](/docs/en/plugins/create#scaffold-a-plugin-that-loads-every-session) so that it loads when you start a session. In the Code tab, send a first message to [start a local session](/docs/en/desktop#start-a-session). If no speaker button appears in the session's title bar, see [Fix a missing speaker button](#fix-a-missing-speaker-button).

**2. Turn on theme sound**

If the speaker button is crossed out, select it. The three notes play once to confirm that sound is on, and the noise fades in.

With sound on, the speaker icon turns blue:

![The speaker button with a blue icon, and a menu arrow to its right.](https://mintcdn.com/claude-code/dPifexZooABIGKLL/images/mods-theme-sound-button.png?fit=max\&auto=format\&n=dPifexZooABIGKLL\&q=85\&s=f2f508f9795418eb8b3831331ed9e83c)

To change the volume or turn off the noise, open the menu beside the button.

**3. Hear the cue**

Send another message. The three notes play when Claude finishes.

#### When each theme sound plays

Theme sound is off until the user turns it on with the speaker button. It then stays on for other sessions and themes on that device until the user turns it off, signs out, or switches accounts. Choose a `gain` that suits a user who hears your theme as soon as it loads.

The Desktop app plays each sound by itself at these moments, and a mod can't trigger one:

| Sound | When it plays |
| :- | :- |
| `ambience` | While the session's window has focus. It pauses after 10 minutes with no input and resumes at the next input. |
| `cues.send` | The user sends a message |
| `cues.tool` | Claude starts a tool call |
| `cues.compact` | The conversation is compacted |
| `cues.done` | Claude finishes a turn, unless the user stopped it or queued another message |
| `cues.ask` | A permission prompt or a question appears |
| `cues.error` | A turn ends in an error |
| `cues.click` | The user clicks the background where no message, control, or panel covers it |

When the user turns on sound or picks a volume, they also hear one cue, the first the theme has in this order: `send`, `done`, `tool`, `compact`, `ask`, `error`.

Expect fewer of the table's sounds during an unanswered prompt, during speech, and in a window without focus. To hear all of them again:

* **A permission prompt or a question is waiting**: answer it. Until then, only `cues.ask` can play.
* **Dictation, a voice call, or a reply read aloud is in progress**: end it. Until then, the ambience and cues stay silent.
* **The window doesn't have focus**: click in the window. Until then, only `cues.done` can play.

#### Fix a missing speaker button

If the session's title bar shows no speaker button, check your version, whether the mod loaded, and the `$.theme` calls in the session:

* **Old version**: if `/status` in the Code tab shows a version before v2.1.329, [update the Desktop app](/docs/en/desktop#claude-code-version-in-the-code-tab) and start a new local session. On those versions, the call fails with an error such as `theme.set does not know the attribute "sound"`.
* **Mod not loaded**: follow [Find out why a mod does nothing](/docs/en/plugins/mods/troubleshoot#find-out-why-a-mod-does-nothing).
* **Value out of range**: the call fails, so with the example's `catch` block the theme loads without sound. Find the error that the example logs in the transcript, and fix the field it names, as in `sound.cues.done.layers[0].gain is a number, 0 to 1`.
* **Another `$.theme` call**: when any mod makes a later `$.theme.set` call without `sound`, or calls `$.theme.clear()`, the sound disappears. The button disappears too unless the app is showing it for a [`$.audio.play` clip](/docs/en/plugins/mods/troubleshoot#an-audio-clip-doesnt-play). In your own mod, pass `sound` in the same call as the rest of the theme. Turn off any other mod that sets a theme.

## Build a tree from elements

What a `ui.render` hook returns is an element tree: a description of what to draw, made of boxes, text, and controls nested inside each other.

To get the elements, call `$.ui.resolve(e)` in your hook, as in `const { Box, Text, Button } = $.ui.resolve(e)`. Each element is a function. You pass it props, and you put the elements and strings that go inside it in `children`.

Select a tab to see each of the most common elements and how the terminal draws it:

> [tab] Text
>
> `Text` draws a string, with optional styling such as `bold` and `color`:
>
> ```javascript theme={null}
> Text({ children: ['This is the first tab.'] })
> ```
>
> ```text theme={null}
> This is the first tab.
> ```

> [tab] Box
>
> `Box` arranges what's inside it, in a row or a column. This one puts a button and a line of text side by side, two columns apart:
>
> ```javascript theme={null}
> Box({
>   flexDirection: 'row',
>   columnGap: 2,
>   children: [
>     Button({ key: 'more', label: 'Add one', onPress: addOne }),
>     Text({ children: ['Count: 0'] }),
>   ],
> })
> ```
>
> ```text theme={null}
> [ Add one ]  Count: 0
> ```

> [tab] Button
>
> `Button` is a control the user can press. It runs your `onPress` callback. With `plain: true` it has no brackets and shows its hotkey:
>
> ```javascript theme={null}
> Button({ key: 'more', label: 'Add one', onPress: addOne })
> Button({ key: 'tab-one', label: 'One', hotkey: '1', plain: true, onPress: showTabOne })
> ```
>
> ```text theme={null}
> [ Add one ]
> 1: One
> ```

> [tab] Input
>
> `Input` is a text field. It runs your `onSubmit` callback with the text when the user presses Enter:
>
> ```javascript theme={null}
> Input({
>   key: 'new-note',
>   label: 'Note',
>   placeholder: 'Type a note and press Enter',
>   value: '',
>   submitLabel: 'add',
>   onSubmit: addNote,
> })
> ```
>
> ```text theme={null}
> Note: Type a note and press Enter
> ```
>
> Set `rows` to 2 or more for [a field that holds several lines](/docs/en/plugins/mods/gallery#input).

The [interface gallery](/docs/en/plugins/mods/gallery) has samples and screenshots of most elements. This table lists the main elements:

| Element | What it draws | Where |
| :- | :- | :- |
| `Box` | A flex container that takes layout props such as `flexDirection`, [`borderStyle`](/docs/en/plugins/mods/reference#box-border-styles), `width`, and `overflowX`. Spacing props such as `columnGap` and `padding` take a number or a [step name](/docs/en/plugins/mods/reference#box-spacing-steps) from `'xs'` to `'xl'`. `overflowX` requires Claude Code v2.1.326 or later. | Everywhere |
| `Text` | Styled text. Takes `color`, `bold`, `dimColor`, `italic`, `wrap`, `maxLines`, and others such as [`weight`](/docs/en/plugins/mods/reference#text-typography). A `color` is a theme key or a color such as `'red'`. A `wrap` is a value such as `'wrap'`, `'truncate'`, `'truncate-start'`, `'truncate-middle'`, `'truncate-end'`, or `'clip'`. `maxLines` and `'clip'` require Claude Code v2.1.326 or later. | Everywhere |
| `Button` | A control that calls `onPress` | Everywhere |
| `Link`, `Code`, `Markdown` | A link with `href` and an optional `label`, a code block, and text formatted the way Claude's replies are. `Markdown` takes its content in a `text` prop, not in `children`, and needs a `key` when you pass `onLinkPress`. | Everywhere |
| `Input`, `Select` | A text field and a dropdown | Terminal, Desktop, VS Code |
| `Shader` | A [backdrop drawn on the GPU](#animate-a-backdrop-with-a-shader) over an `Svg` | Desktop |
| `Svg` | An SVG document | Desktop, VS Code |
| `Client` | A region drawn by a second file of yours, for animation and pointer input. That file gets no mods API. It reaches your hooks by posting data, which arrives as a `ui.message` event. If it fails to load, draw, or run, your hooks receive a [`ui.fault`](/docs/en/plugins/mods/reference#interface) event. | Terminal, Desktop |
| `Raster` | A [grid of colored cells](#draw-a-grid-of-colored-cells) | Terminal |
| `Image` | A [picture](/docs/en/plugins/mods/gallery#image-and-client). In the Desktop app, requires Claude Code v2.1.337 or later [in the Code tab](/docs/en/desktop#claude-code-version-in-the-code-tab). | Terminal, Desktop |

> [!NOTE]
>
> Spacing step names and the `Text` props `size`, `weight`, `mono`, and `tabular` require Claude Code v2.1.299 or later. On an earlier release, a tree that uses one doesn't draw.

If your module is a `.tsx` or `.jsx` file, you can write the tree as JSX. Destructure the elements from `$.ui.resolve(e)` first.

If your drawing doesn't show up, check its tree for a prop an element doesn't take or a child where none goes. A hook that returns such a tree [fails](/docs/en/plugins/mods/events#handle-a-hook-that-fails), and a [`hook skipped` line](/docs/en/plugins/mods/troubleshoot#a-pane-or-band-is-empty) names your mod and the rule the tree broke. For a `Text` in a pane with a prop named `bogusProp`, that line reads:

```text theme={null}
my-mod: ui.render hook skipped: returned the wrong shape (a tree Pane refuses: Text prop "bogusProp" is not allowed)
```

### `Link` in the Desktop app and VS Code

In the Desktop app and the VS Code extension, a `Link` draws as plain text unless its `href` meets these requirements:

* **Scheme and host**: an `https:` URL, or an `http://localhost` URL such as `http://localhost:3000`
* **No `@`**: write an `@` in the path or query as `%40`
* **Spelling**: what `new URL(href).href` returns, apart from a missing `/` after the host. That excludes an uppercase host, a space, and `:443` on an `https:` URL.

In the terminal, these requirements don't apply.

### When a `Client` fails

In the terminal, when the file a `Client` runs fails, a dimmed line such as `my-mod: Client client/spinner.js: boom` takes the `Client`'s place, and the rest of your drawing still shows.

If your mod handles `ui.fault`, Claude Code then [draws the site again](#when-claude-code-redraws-without-being-asked). The event requires Claude Code v2.1.289 or later.

### Draw a grid of colored cells

For a heat map, a sparkline, or a game board in the terminal, draw one `Raster` and not a `Box` for each cell. A `Raster` takes a `key`, its size in `columns` and `rows`, and `cells`, a base64 string that packs every cell. Each cell is three numbers: the character's code point, its color, and its background color. A color is a 24-bit RGB value in hexadecimal, such as `0xc62828` for a red. The value `0x01000000`, one above that range, means the terminal's default.

Apps other than the terminal have no `Raster`, so check `e.surface` and draw text there. This pane body draws a three by two heat map:

```javascript theme={null}
// The value that means "use the terminal's default color"
const DEFAULT_COLOR = 0x01000000

// Pack rows of [character, color] pairs into the one string a Raster takes
// One cell is three numbers: the character's code point, its color, and its background
function cellsOf(rows) {
  const numbers = rows.flat().flatMap(([char, color]) => [char.codePointAt(0), color, DEFAULT_COLOR])
  return new Uint8Array(Uint32Array.from(numbers).buffer).toBase64()
}

on('ui.render', { component: 'Pane' }, async ($, e, next) => {
  // Draw only in the pane opened with the id 'heat'
  if (e.requestId !== 'heat') return next(e)
  const { Box, Text, Raster } = $.ui.resolve(e)
  // Two rows of three cells, each a block character and its color
  const rows = [
    [['█', 0x2e7d32], ['█', 0xf9a825], ['█', 0xc62828]],
    [['█', 0x2e7d32], ['█', 0x2e7d32], ['█', 0xf9a825]],
  ]
  if (e.surface !== 'terminal') {
    return Text({ children: ['The heat map needs the terminal.'] })
  }
  return Box({
    flexDirection: 'column',
    children: [Raster({ key: 'grid', columns: 3, rows: 2, cells: cellsOf(rows) })],
  })
})
```

In the terminal, the pane shows the grid:

![A pane in the terminal that holds a small grid of colored blocks, two rows of three. The top row is green, amber, and red. The bottom row is green, green, and amber.](https://mintcdn.com/claude-code/dgiVO_Od1X1faduV/images/mods-heat-map.svg?fit=max\&auto=format\&n=dgiVO_Od1X1faduV\&q=85\&s=b91bcce3bad74bc851149133d4acc5d5)

The `rows` array is the part you'd change, and `cellsOf` turns it into the packed string. The hook draws only in a pane whose `id` is `heat`, so open one with `$.ui.open({ id: 'heat' })` from a command, as the [`hello-tabs` example](#build-a-pane-with-tabs) opens its pane.

Each character has to be one cell wide. To animate a `Raster` that's already on screen, call `$.ui.blit` with the pane's `id` as `requestId`, the `Raster`'s `key`, the same size, and new cells. For this example, that's `$.ui.blit({ requestId: 'heat', key: 'grid', columns: 3, rows: 2, cells: cellsOf(newRows) })`. It repaints that one element without running your `ui.render` hook again.

## Respond to presses and typing

When the user presses a button, types into a field, or picks from a list your mod drew, Claude Code calls that control's callback, which runs in your module. Each control takes its own callbacks:

* **`Button`**: takes `onPress(e)`, where `e.surface` is the app the press came from
* **`Input`**: takes `onSubmit(value)` and `onInput(value)`
* **`Select`**: takes `onSelect(value)` with its choices in `options`, a list of at least one choice with unique values, such as `[{ value: 'sm', label: 'Small' }, { value: 'lg', label: 'Large' }]`

### Which controls need a `key`

Give every `Input` and `Select` a `key` prop, such as `key: 'size'`. A `Button` can go without a `key` when it has a `label` prop or a single string child. Its key is then the `label` value or that string.

Tests and other mods identify a control by its key:

* **Tests**: a [test](/docs/en/plugins/mods/test#test-a-drawing) presses or types into a control by its key.
* **Other mods**: Claude Code fires [`ui.press`, `ui.input`, or `ui.select`](/docs/en/plugins/mods/reference#interface) with the control's key in `e.element` before it runs the control's callback. Another mod's hook can also [run for that event](/docs/en/plugins/mods/events#hook-other-mods-drawings-and-controls). That hook sees what the user typed into your `Input` and can change that text or keep your callback from running. The mods API gives that mod no method to press your buttons.

If a message says `needs a key` or `is drawn twice`, [find the cause by that message](/docs/en/plugins/mods/troubleshoot#needs-a-key).

### Keyboard focus and hotkeys

The user presses a key, Claude Code decides which of your controls it's for, and that control's callback runs. Apart from a [digit hotkey on the band or an `action` binding](/docs/en/plugins/mods/reference#look-up), that happens only while your pane or band has keyboard focus.

In the [VS Code extension](#draw-in-the-vs-code-extension), buttons have no hotkeys: the user clicks a button or presses Enter on it, and types into fields.

#### How a pane gets keyboard focus

A pane gets keyboard focus when:

* Your mod opens it with `focus: true` from a command or a press
* The user presses Ctrl+X then Tab
* The user clicks it, which in the terminal needs [fullscreen rendering](/docs/en/fullscreen)

Claude Code grants `focus: true` only while the prompt is empty and nothing else has keyboard focus. A pane that opens while the user is typing doesn't take their keystrokes.

#### What each key does

This table lists what a key does while your pane or band has keyboard focus:

| Key | What it does |
| :- | :- |
| Tab | Moves to the next control |
| Up and Down | Move between controls while your drawing fits. When the pane or band has more rows than it can show, they scroll it. In an `Input` in the terminal, they [move between the field's rows](/docs/en/plugins/mods/gallery#input), and from its first or last row they move to the control before or after it. |
| Enter | Presses the focused `Button`, submits the focused `Input`, or picks in a `Select` |
| A button's hotkey | Presses that button. While an `Input` has the focus, every printable key goes to the field. |
| Page Up, Page Down, Home, and End | Scroll your pane or band when it has more rows than it can show |
| Ctrl+X then an arrow key | Resizes your pane. Left or Up gives it more room, and Right or Down gives the room back. A pane beside the transcript stops widening at 45% of the terminal's width. |
| Ctrl+X then X | Closes your pane, even while one of its fields has the focus |
| Ctrl+X then Ctrl+A | [Collapses the band](#when-the-user-collapses-the-band) to one row while a mod draws there, or expands it again. These keys also work while the prompt has the focus. |
| Esc | Returns keyboard focus to the prompt. With `closeOnEscape: true`, it also closes the pane. |

#### Set a hotkey and the first focus

* **`hotkey`**: to let the user press a `Button` with one key, give it a `hotkey` of one digit or one lowercase letter, as in `hotkey: 'a'`
* **`autoFocus`**: to choose which control has the focus when the pane opens, add `autoFocus: true` to it. In the [VS Code extension](#draw-in-the-vs-code-extension), `autoFocus` does nothing: the control draws as if you had left it out, and you don't need to change anything. The prop accepts only `true`, so omit it on the other controls.

How a hotkey shows depends on the button and the app:

| Button | In the terminal | In the Desktop app | In the VS Code extension |
| :- | :- | :- | :- |
| With brackets, the default | `[ Add one ]`, with no hotkey shown | A small key beside the label, or beside the [children](/docs/en/plugins/mods/reference#button-children) if the button has any | The label, and the hotkey does nothing |
| With `plain: true` | `1: One` | A small key beside the label, or beside the children if the button has any | The label, and the hotkey does nothing |

In the terminal, name the key in a bracketed button's label, or use `plain: true`, so the user can see what to press. The [type declarations](/docs/en/plugins/mods/reference#look-up) have the other `Button` rules: `action`, digit hotkeys on the band, and two buttons on one hotkey.

#### When the user collapses the band

In the terminal, while a mod draws in the band, the user can collapse the band to one row to get it out of the way:

* **Click `[-]`**: while the band is expanded, Claude Code draws this mark at the right end of its first row. In [fullscreen rendering](/docs/en/fullscreen), the user clicks it to collapse the band.
* **Press Ctrl+X then Ctrl+A**: this works whether the prompt, the band, or a pane has keyboard focus. The user can [bind other keys](/docs/en/keybindings#above-prompt-actions) to it through the `abovePrompt:toggle` action.

A collapsed band hides everything the mods draw there and shows one dim row instead, which names the keys that expand it as the user has them bound:

```text theme={null}
▸ plugin panel hidden · ctrl+x ctrl+a or click to show
```

The same keys, or in fullscreen rendering a click on the row, expand the band again. Until then, nothing presses a button in it. If the band has keyboard focus when the user collapses it, the focus returns to the prompt, and Ctrl+X then Tab skips the band while it's collapsed.

The band stays collapsed until the user expands it, even after `/clear`, and is expanded again the next time Claude Code starts. Your mod can't expand it. Don't make the band the only place your mod shows something the user has to answer. To show that elsewhere only while the band is collapsed, read `e.props.isCollapsed` in your `ui.render` hook, which keeps running. `isCollapsed` requires Claude Code v2.1.321 or later.

### Take typed input and draw a row for each item

Many panes are a text field with a list under it. The example in this section is a notes pane: you type a note and press Enter to add it, and each note has an `x` button that deletes it. With two notes added, the terminal draws the pane this way:

```text theme={null}
╭────────────────────────────────────────────────────────✕─╮
│ Note: Type a note and press Enter ⏎ add                  │
│ x buy milk                                               │
│ x call bob                                               │
╰──────────────────────────────────────────────────────────╯
```

The `✕` on the top border is Claude Code's own mark for closing the pane.

The example uses these techniques:

* **Take typed input**: an `Input` calls `onSubmit(value)` with the field's text when the user presses Enter, and `onInput(value)` on every change
* **Draw a list**: map your data to one row each, and give every row's button its own `key`

This hook draws the pane's content:

```javascript theme={null}
// The list the pane draws
let notes = []

on('ui.render', { component: 'Pane' }, async ($, e, next) => {
  // Draw only in the pane opened with the id 'notes'
  if (e.requestId !== 'notes') return next(e)
  const { Box, Text, Button, Input } = $.ui.resolve(e)
  const redraw = () => $.ui.invalidate('ui.render')

  return Box({
    flexDirection: 'column',
    children: [
      Input({
        key: 'new-note',
        label: 'Note',
        placeholder: 'Type a note and press Enter',
        // The text the field starts with
        value: '',
        submitLabel: 'add',
        autoFocus: true,
        // Runs when you press Enter in the field
        onSubmit: async (value) => {
          // Ignore an empty line
          if (!value.trim()) return
          notes = [...notes, value.trim()]
          redraw()
          await $.store.set('notes', notes)
        },
      }),
      // One row for each note: a delete button, then the note's text
      ...notes.map((note, i) =>
        Box({
          flexDirection: 'row',
          columnGap: 1,
          children: [
            Button({
              // A key of its own, so each row's button can be told apart
              key: 'delete-' + i,
              label: 'x',
              plain: true,
              onPress: async () => {
                notes = notes.filter((_, j) => j !== i)
                redraw()
                await $.store.set('notes', notes)
              },
            }),
            Text({ children: [note] }),
          ],
        }),
      ),
    ],
  })
})
```

In the pane, you can add and delete notes:

* **Add a note**: type a line and press Enter. The line appears as a new row, and the field empties.
* **Delete a note**: press Tab until the note's `x` button has the focus, then press Enter. The `x` is the button's label and not a hotkey, so typing the letter doesn't press it.

Each change follows the same render cycle as `hello-tabs`: the callback changes `notes`, calls `redraw`, and saves the list to `$.store`. If your hook draws the pane again while the user is typing a note, the field keeps their text as long as the hook passes the same `value` each time. To replace their text with your own, pass a different `value`.

The example saves the notes and doesn't load them. To bring them back in the next local session, read them in a `session.start` hook, the way `hello-tabs` reads `count`.

These props make up the field's line, `Note: Type a note and press Enter ⏎ add`:

| Prop | In the example | What it is |
| :- | :- | :- |
| `label` | `Note` | The text before the field. The terminal draws `: ` after it. |
| `placeholder` | `Type a note and press Enter` | Dim text that shows while the field is empty |
| `value` | `''` | The text the field starts with. It's empty here, so the placeholder shows. |
| `submitLabel` | `add` | The word after `⏎` that says what Enter does |

Submitting an `Input` doesn't start a turn unless your callback calls [`$.prompt.submit`](/docs/en/plugins/mods/api#start-a-turn-from-a-background-job).

## Redraw a site

A drawing is a snapshot: it shows what your `ui.render` hook returned the last time the hook ran. To show something new, the hook has to run again. Claude Code runs it again for some changes, and your mod asks for the rest.

### When Claude Code redraws without being asked

Claude Code runs your `ui.render` hook again when the site's props change or the terminal's width changes. When a `Client` in the site fails and your mod handles [`ui.fault`](#when-a-client-fails), Claude Code runs the hook once more after your `ui.fault` hooks return, so your `ui.render` hook can omit the `Client`. It doesn't run the hook on a timer, and it can't tell when a variable in your module changes.

### Redraw when your data changes

To have your sites drawn again after your own data changes, call `$.ui.invalidate('ui.render')`. This pane counts presses. The button's callback changes `count`, then asks for a redraw:

```javascript theme={null}
let count = 0

on('ui.render', { component: 'Pane' }, async ($, e, next) => {
  if (e.requestId !== 'counter') return next(e)
  const { Box, Text, Button } = $.ui.resolve(e)
  return Box({
    flexDirection: 'row',
    columnGap: 2,
    children: [
      Button({
        key: 'more',
        label: 'Add one',
        onPress: () => {
          count += 1
          // The data changed, so ask Claude Code to draw the pane again
          $.ui.invalidate('ui.render')
        },
      }),
      Text({ children: ['Count: ' + count] }),
    ],
  })
})
```

Each press raises the number in the pane. The [`hello-tabs` example](#build-a-pane-with-tabs) wraps the same call in its `redraw` function.

A value you keep in [`$.state`](#keep-a-value-in-\$-state) doesn't need the call, because writing the value redraws the sites that read it.

### Redraw on a timer

To keep a clock, a countdown, or a value from outside the session current, redraw on a schedule. Start a timer in the module's `session.start` hook. If the module already has one, as `hello-tabs` does, add the [`$.clock.every`](/docs/en/plugins/mods/api#run-work-in-the-background) line to it:

```javascript theme={null}
on('session.start', async ($, e, next) => {
  // Every 1000 milliseconds, ask Claude Code to draw your sites again
  $.clock.every(1000, () => $.ui.invalidate('ui.render'))
  return next(e)
})
```

Claude Code now runs your `ui.render` hook once a second. The timer stops after the module reloads, and the new instance of the module starts its own.

### How often a site can redraw

Claude Code throttles redraws of a site, so your mod can call `$.ui.invalidate` as often as its data changes. For how often each site can redraw, see the [limits table](/docs/en/plugins/mods/reference#limits).

Calls that come faster than the limit are coalesced into one redraw. That redraw runs your hook once, and the hook reads your data as it is at that moment, so the latest value shows and the values in between don't. An animation can't run faster than the limit.

## Keep state

Where a mod keeps a value decides how long the value lasts: until the module reloads, until the session ends, or from one session to the next. Choose by how long the value has to last:

| Keep it in | It lasts until | Use it for |
| :- | :- | :- |
| A module-level variable | The module reloads, such as when you edit the module during development | Values you can lose, such as the `tab` variable in the `hello-tabs` mod |
| `$.state` | The session ends, or the user runs `/clear`, `/resume`, or `/branch` | Values a drawing depends on that should survive a reload |
| `$.store` | Your mod deletes it, or no session reads or writes the store for [`cleanupPeriodDays`](/docs/en/settings-reference#cleanupperioddays). In an Anthropic-hosted cloud session, [values can be missing sooner](#store-in-cloud-sessions). | Settings, history, anything the user expects to find next time |

`$.store` is a key-value store, saved as a JSON file of your plugin's own under `~/.claude/plugins/store/`. `$.store.get(key)` resolves to the value or `undefined`, and `$.store.set(key, value)` takes any JSON value.

### Handle missing `$.store` values in cloud sessions

In an Anthropic-hosted [cloud environment](/docs/en/cloud-environments), Claude Code saves `$.store` on the session's VM, so `$.store.get` resolves to `undefined` for a key your mod saved only on another machine or VM. Give each value a default, as in `(await $.store.get('count')) ?? 0`, to cover cases such as these:

* **A user starts a new cloud session**: it begins without the values that earlier local or cloud sessions saved
* **A user reopens a session after its VM was [reclaimed](/docs/en/claude-code-on-the-web#environment-expired)**: it runs on a fresh VM, without the values it saved itself

### Keep a value in `$.state`

`$.state` holds values for the length of a session, and it redraws for you. It's reactive state: a `ui.render` hook that reads a value subscribes to it, so Claude Code redraws that site each time you write the value, and you don't call `$.ui.invalidate`. A value in `$.state` also survives a reload of the module, which a variable doesn't.

To set it up, declare your values, point your manifest at the declaration, then define and use each value. The examples move the `count` from `hello-tabs` into `$.state`.

#### Declare the values

Declare the values in a type declaration file. The outer key is your plugin's name, and each entry under it is a value and its type. Save this as `hello-tabs/types/index.d.ts`:

```typescript hello-tabs/types/index.d.ts theme={null}
declare module 'claude-code' {
  interface PluginState {
    'hello-tabs': {
      tab: 'one' | 'two'
      count: number
    }
  }
}
```

#### Point the manifest at the declaration

To let `claude plugin validate` check your code against that file, add a `types` field to the manifest with its path:

```json hello-tabs/.claude-plugin/plugin.json theme={null}
{
  "name": "hello-tabs",
  "version": "0.1.0",
  "description": "Opens a pane with two tabs and a counter",
  "author": { "name": "Your Name" },
  "types": "./types/index.d.ts"
}
```

#### Define, read, and write a value

In your module, define each value with a default, read it while drawing, and write it from a callback. `atom` names a value and its default, `read` returns it, and `update` writes it. The three helpers call `$.state.get` and `$.state.set` for you:

```javascript theme={null}
import { atom, read, update } from 'claude-code'

// At the top of the module: name the value and give its default
const count = atom({ plugin: 'hello-tabs', key: 'count' }, 0)

// In the ui.render hook: read the value to draw it
const n = await read($, count)

// In a Button: write a new value from the old one
onPress: () => update($, count, (value) => value + 1)
```

Because the `ui.render` hook read `count`, Claude Code runs the hook again each time the button writes it.

These rules apply to the code:

* **Write `plugin` and `key` as string literals**: `claude plugin validate` reads them from your source
* **Hold the result of each `atom` call in a `const`**: if you declare `count` with `let`, validation fails with `takes a source the scan can read`
* **Declare every value in the type declaration file**: otherwise validation fails with `hello-tabs.count is not declared`
* **Write from a callback or another event's hook**: a `ui.render` hook can read state and can't write it, so write from `onPress`, `onSubmit`, or a hook for another event

#### Change `hello-tabs` to use `$.state`

To move `count` in `hello-tabs` into `$.state`, change every line that uses it:

* **At the top of the module**: add the `import` line, and replace `let count = 0` with the `atom` line
* **In the `ui.render` hook**: add the `read` line before `tabButton`, and draw `'Count: ' + n` in the `Text`
* **In the Add one button**: replace `onPress` with the one in [Save from more than one session](#save-from-more-than-one-session), which saves the count as well as writing it
* **In the `session.start` hook**: replace the two lines that read `saved` with the `loadCount` call from [Load a saved value again after `/clear`](#load-a-saved-value-again-after-clear)

Keep `redraw` for the tab buttons, because `tab` is still a variable.

### Load a saved value again after `/clear`

If your mod copies a `$.store` value into `$.state` at the `session.start` event, copy the value again in a [`classic.SessionStart`](/docs/en/plugins/mods/events#hook-the-settings-hook-events) hook. The `/clear`, `/resume`, and `/branch` commands reset the `$.state` value to its default and fire the `classic.SessionStart` event. If you skip the hook, your drawing shows the default, and a callback that saves the `$.state` value overwrites what you stored.

This code loads `count` from both hooks. It builds on the `$.state` version of `hello-tabs`, where `count` is an atom and `update` is imported. Put `loadCount` above `register`, and add the `loadCount` call to the `session.start` hook you already have. `classic.SessionStart` also fires at startup and after compaction, which doesn't reset `$.state`, so the filter on `source` keeps the hook to the three resets:

```javascript theme={null}
// Copy the saved count from $.store into $.state, or 0 if nothing is saved
async function loadCount($) {
  const saved = Number((await $.store.get('count')) ?? 0)
  await update($, count, () => saved)
}

// Runs before your first prompt, and again after a reload
on('session.start', async ($, e, next) => {
  await loadCount($)
  return next(e)
})

// Runs again after /clear, /resume, and /branch, which reports fork
on('classic.SessionStart', { source: ['clear', 'resume', 'fork'] }, async ($, e, next) => {
  await loadCount($)
  return next(e)
})
```

With both hooks in place, the pane shows the saved count after `/clear` and not `0`, and the next press of **Add one** adds to the saved count.

`loadCount` writes the stored value over the one in `$.state`, and `session.start` fires again each time the module reloads. To keep the store from falling behind, save on every change, as the **Add one** button does.

To check the reload without a session, [test the drawing after `/clear`](/docs/en/plugins/mods/test#test-a-drawing-after-clear).

### Save from more than one session

Local sessions on your machine that run your mod share one `$.store`. A `get` followed by a `set` isn't atomic. When two sessions each read a value, change it, and write it back, they race, and the second write replaces the first.

To make a lost write less likely, do the following:

* **Give each item its own key**: a `set` changes only its own key, so sessions that write different keys don't overwrite each other
* **Read again right before you write**: for a value that several sessions change, `get` the key in the callback and build the new value from that, not from a copy you loaded at `session.start`. Another session's write is still lost if it lands between your `get` and your `set`.

This button adds one to whatever the store holds now, then updates the drawing:

```javascript theme={null}
onPress: async () => {
  // Read what the store holds now, which another session may have changed
  const saved = Number((await $.store.get('count')) ?? 0)
  // Save the new count, then show it
  await $.store.set('count', saved + 1)
  await update($, count, () => saved + 1)
}
```

If a second session has pressed its own button three times since this session started, this press shows and saves a count that includes those three.

## Next steps

* [React to events](/docs/en/plugins/mods/events): feed your drawing from tool calls and turns
* [Use the mods API](/docs/en/plugins/mods/api): feed your drawing from timers and model calls
* [Test a drawing](/docs/en/plugins/mods/test#test-a-drawing): press your buttons from a test, on more than one surface
* [Mods reference](/docs/en/plugins/mods/reference): where to look up a prop, which app draws each site, and the limits