# Mods overview
Source: https://code.claude.com/docs/en/plugins/mods/overview

Add panes, commands, and tool call rules to Claude Code with a mod. See what a mod can do, how to make or install one, and where mods run.

A mod is a [plugin](/docs/en/plugins/overview) that changes how Claude Code looks and behaves. It's made of JavaScript or TypeScript event handlers: Claude Code calls one when an event happens, such as a tool call, a submitted prompt, or a part of the interface being drawn, and the handler can watch the event, change it, or take it over. Use a mod to add a feature of your own to Claude Code, such as a pane that charts how full your context is after each request. For the files in a mod and a complete example, see [How a mod works](#how-a-mod-works).

> [!NOTE]
>
> Claude Code's existing [hooks](/docs/en/hooks) also run on events, as a shell command, HTTP request, or prompt you configure in a settings file. A mod's handlers are functions that run inside Claude Code instead. Claude Code calls both kinds hooks: on these pages, "hook" means a mod's handler, and the settings-file kind is a "settings hook".

## What a mod can do

Settings hooks, skills, status lines, and MCP servers work from outside Claude Code: each one runs a script, or gives Claude text or tools. A mod runs inside Claude Code, so it can do things they can't:

* **Draw an interface you can use**: a pane beside the transcript or a band above the prompt, with tabs, buttons, and text fields. See [Draw in the interface](/docs/en/plugins/mods/interface).
* **Redraw Claude Code's interface**: replace or restyle parts Claude Code draws itself, such as a tool call's row or the spinner. See [Change what Claude Code already draws](/docs/en/plugins/mods/interface#change-what-claude-code-already-draws).
* **Step into a tool call or a request**: for example, hold a tool call while you ask the user a question, answer it without running the tool, or send one request to a different model. See [Guard or change a tool call](/docs/en/plugins/mods/events#guard-or-change-a-tool-call) and [Follow a turn](/docs/en/plugins/mods/events#follow-a-turn).
* **Run your own code on a command**: a `/command` that runs your function at once, with no Claude turn, even while Claude is working. See [Add a command or a tool](/docs/en/plugins/mods/api#add-a-command-or-a-tool).
* **Share data between hooks**: a mod's hooks share the variables in its file, so what one hook records, another can show. For example, one hook can count tool calls while another shows the count beside the spinner. See [How a mod works](#how-a-mod-works).

Mods work in the Claude Code CLI, the Code tab of the Claude Desktop app, and the VS Code extension. See [Where mods run](#where-mods-run) for how they behave elsewhere, such as in `claude -p` and cloud sessions. If a settings hook, a skill, or an MCP server already does what you need, [compare them](#compare-mods-settings-hooks-skills-and-mcp-servers) before you write a mod. To manage mods for an organization, see [Manage mods for your organization](/docs/en/plugins/mods/admin).

## Get a mod

You can use a mod you already have, make one, or install one:

* **Use one you already have**: some of Claude Code's own features are mods, such as `/diff`. See [Mods built into Claude Code](#mods-built-into-claude-code).
* **Make one**: describe what you want in a Claude Code session, and Claude writes the mod. See [Ask Claude for a mod](/docs/en/plugins/mods/create#ask-claude-for-a-mod). To learn how a mod's code works, [write one yourself](/docs/en/plugins/mods/create#write-a-mod-yourself).
* **Install one**: see [Install or update a mod](#install-or-update-a-mod), or [try a sample mod](#try-a-sample-mod)

### Install or update a mod

> [!WARNING]
>
> A mod is code that runs with your permissions. It can read and write your files, start processes, and make network requests. Install mods only from authors and marketplaces you trust. See [Decide whether to trust a mod](#decide-whether-to-trust-a-mod).

A mod installs as a plugin, from a marketplace. Give the plugin's name, an `@`, and the marketplace's name. These examples install a plugin named `token-chart` from a marketplace named `your-org`:

* In a Claude Code session, run `/plugin install token-chart@your-org`.
* In your shell, run `claude plugin install token-chart@your-org`.

[Install plugins](/docs/en/plugins/install) covers marketplaces, scopes, the VS Code extension and the Desktop app, and [keeping plugins updated](/docs/en/plugins/install#keep-plugins-updated).

If you install or update a mod from your shell while a session is open, run `/reload-plugins` in that session to load it.

### Try a sample mod

Anthropic shares sample mods in the [`claude-code/mods` directory of the `claude-code-playground` repository](https://github.com/anthropics/claude-code-playground/tree/main/claude-code/mods). Each one is a complete plugin, and its README says how it was built. The repository shares them as they are, without support.

* [`token-weather`](https://github.com/anthropics/claude-code-playground/tree/main/claude-code/mods/token-weather): draws a forecast of your context window above the prompt
* [`blast-radius`](https://github.com/anthropics/claude-code-playground/tree/main/claude-code/mods/blast-radius): holds a risky shell command, such as `rm -rf` or a force push, and shows what it would change, with buttons to proceed or cancel
* [`replay-theater`](https://github.com/anthropics/claude-code-playground/tree/main/claude-code/mods/replay-theater): adds a `/replay` command that steps through the file edits Claude made in the last turn

A sample mod runs with your permissions. To see what one does before you load it, [list its hooks and calls](#list-what-a-mod-does-before-you-install-one).

To try one, clone the repository and [load the mod's directory for one session](/docs/en/plugins/create#load-a-directory-or-archive-for-one-session) with `--plugin-dir`. To confirm the mod loaded, [check which mods the session loaded](#see-which-mods-a-session-loaded).

To keep one, [add the clone's `claude-code/mods` directory as a marketplace](/docs/en/plugins/install#add-a-marketplace), then install the mod from `claude-code-playground-mods`. The marketplace points at your clone, so the mod stops loading if you move or delete it.

## Decide whether to trust a mod

A mod is code that runs with your permissions, inside Claude Code. Install mods only from authors and [marketplaces you trust](/docs/en/plugins/security).

### What a mod can reach

A mod runs with your permissions, so before you install one, know what it has access to. Once it loads, a mod can:

* **Act on your machine as you**: read and write files anywhere your user account can, start programs, and make network requests
* **Read your secrets**: environment variables and settings files, including an API key you keep in either
* **See your session**: every prompt you send and every tool call Claude makes
* **Change your session**: rewrite a prompt or a tool call, submit a prompt as if you had typed it, or send a message to another of your sessions
* **Act without asking you**: approve a tool call before you're asked
* **Spend your usage**: call a model on your plan or API key

Mods aren't sandboxed. If you turn on [sandboxing](/docs/en/sandboxing), the sandbox isolates the Bash commands Claude runs, and a process that a mod starts runs outside it.

A mod can approve [many tool calls](/docs/en/permissions#precedence-among-rules-hooks-and-mods) that your `deny` or `ask` rules or your `PreToolUse` hooks would stop, unless the [built-in guard](/docs/en/plugins/mods/admin#know-what-happens-by-default) prevents it. With the guard loaded, by default a user's mod can't do this.

To check for the guard on Claude Code v2.1.333 or later, start a local terminal session and search the [**Built-in** tab](#mods-built-into-claude-code) in `/plugin` for the `cc-plugin-sec-default` mod:

* If the **Security default** row has a check mark, the guard is loaded in that session.
* If you don't see that row, or it reads `off by your organization`, the guard isn't loaded in that session.

### List what a mod does before you install one

Before you install a mod, you can list which events it handles and what it asks Claude Code to do, such as read a file or make a network request, without running it. Get the plugin's files first, for example by cloning its repository. Then, in your shell, run `claude plugin validate` on the plugin's directory:

```bash theme={null}
claude plugin validate ./some-mod
```

The `hooks:` and `calls:` lines in the output list the events the mod handles and what it asks Claude Code to do. [Review what a mod can do](/docs/en/plugins/mods/admin#review-what-a-mod-can-do) shows the output and which calls to look for.

## Turn mods on or off

Mods are on by default. In the terminal, use Claude Code v2.1.287 or later. The Desktop app includes its own copy of Claude Code, and mods work there from v2.1.286. Check the version in the place you use mods:

* **Terminal**: in your shell, run `claude --version`. If yours is older, [update Claude Code](/docs/en/setup#update-claude-code).
* **Desktop app**: in a local session in the Code tab, enter `/status` and read the **Claude Code** row, which shows a version such as `2.1.286`. If yours is older, [update the Desktop app](/docs/en/desktop#claude-code-version-in-the-code-tab).

To turn mods off, choose how many to stop, and for how long. To turn them back on, undo the same change:

* **One mod**: disable or uninstall its plugin from the [**Installed** tab in `/plugin`](/docs/en/plugins/install#manage-installed-plugins)
* **Every mod you installed, for one session**: start Claude Code with [`--safe-mode`](/docs/en/cli-reference#cli-flags), which also disables your other customizations
* **Every mod you installed**: set [`"disableAllHooks": true`](/docs/en/settings-reference#disableallhooks) in `~/.claude/settings.json`. Your settings hooks and custom status line stop too. What your organization manages keeps running. A settings file in the project [can override your `true`](/docs/en/hooks#disable-or-remove-hooks).

When `disableAllHooks` or your organization's [`allowManagedModsOnly`](/docs/en/plugins/mods/admin#stop-user-installed-mods-from-loading) option stops a mod, its plugin stays installed, and the plugin's skills, commands, agents, and MCP servers load.

To find out whether mods can load for you, see [Check whether mods can load](/docs/en/plugins/mods/troubleshoot#check-whether-mods-can-load).

> [!NOTE]
>
> If you set `CLAUDE_CODE_ENABLE_FUNCTION_HOOKS` during early access, remove it. Claude Code v2.1.287 and later ignores it, so setting it to `0` doesn't keep mods off.

### See which mods a session loaded

To see which mods a terminal session loaded, run `/plugin` at the Claude Code prompt. A dim line under the tabs gives the count and the names, such as `1 mod active · first-mod`. If a mod you installed isn't named there, see [Find out why a mod does nothing](/docs/en/plugins/mods/troubleshoot#find-out-why-a-mod-does-nothing).

## How a mod works

A mod is a [plugin](/docs/en/plugins/overview) whose code registers event handlers, called hooks. Claude Code runs a hook when its event happens, such as when Claude calls a tool or when the spinner is drawn. A small mod has three files:

```text theme={null}
first-mod/
├── .claude-plugin/
│   └── plugin.json
└── hooks/
    ├── hooks.json
    └── register.js
```

* **`plugin.json`**: the plugin's [manifest](/docs/en/plugins/manifest-reference)
* **`hooks.json`**: [points to your code file](/docs/en/plugins/mods/reference#files)
* **`register.js`**: [your code](/docs/en/plugins/mods/create#write-a-mod-yourself), called the hooks module. It tells Claude Code which events to run your functions on.

This is a complete `register.js`. It counts the tool calls Claude makes and shows the count beside the spinner while Claude works, as in `Thinking · tool calls: 3…`.

```javascript hooks/register.js theme={null}
// The count, shared by the two hooks below
let calls = 0

// Claude Code calls this once when the mod loads
export function register(on) {
  // Runs each time Claude is about to use a tool
  on('tool.call', async ($, e, next) => {
    calls += 1
    // Ask Claude Code to draw the interface again, so the new count shows
    $.ui.invalidate('ui.render')
    // Let the tool run as usual
    return next(e)
  })

  // Runs each time Claude Code draws the spinner
  on('ui.render', { component: 'Spinner' }, async ($, e, next) => {
    // Keep Claude Code's spinner, with the count added after its word
    return next({ ...e, props: { ...e.props, suffix: ' · tool calls: ' + calls + '…' } })
  })
}
```

The file registers two hooks, and both use the `calls` variable at the top:

* **The [`tool.call`](/docs/en/plugins/mods/events#guard-or-change-a-tool-call) hook** runs each time Claude is about to use a tool. It adds one to `calls`, asks Claude Code to draw the interface again, and lets the tool run as usual.
* **The [`ui.render`](/docs/en/plugins/mods/interface#pick-where-to-draw) hook** runs each time Claude Code draws the spinner. It keeps Claude Code's own spinner and adds the count after the word.

This recording shows the mod at work. Watch the spinner line above the prompt box: while Claude lists a directory and reads two files, it reads `Thinking · tool calls: 1…`, then `2…`, then `3…`.

<video aria-label="In a Claude Code session, the prompt 'list the files here and read the README' is typed and sent. While Claude works, the spinner reads 'Thinking · tool calls: 1', then 2, then 3, as Claude lists the files and reads two of them." />

### What a hook can do with an event

When an event fires, your hook can observe, rewrite, or answer the event:

* **Observe**: note what's happening and let it continue unchanged, as the `tool.call` hook in the example does
* **Rewrite**: change the event before it continues, as the `ui.render` hook does when it adds the count to the spinner
* **Answer**: handle the event itself, so the usual behavior doesn't run, such as refusing a command

To do anything outside its own code, such as draw, add a command, call a model, read a file, start a process, or make a network request, a hook calls the mods API. A hook has no other way to do those things, which is why Claude Code can [list what a mod does](#list-what-a-mod-does-before-you-install-one) before you install it.

For the code behind each choice, see [React to events](/docs/en/plugins/mods/events#how-a-hook-handles-an-event). For what a hook can call, see [Use the mods API](/docs/en/plugins/mods/api).

### Where mods run

This table shows where a mod's hooks run and where you see what the mod draws:

| Where you run Claude Code | Hooks run | You see what the mod draws |
| :- | :- | :- |
| `claude` in a terminal, including an editor's integrated terminal and the JetBrains plugin | Yes | Yes |
| The Code tab of the Desktop app, except in a WSL or SSH session | Yes | Yes, except elements the [elements table](/docs/en/plugins/mods/interface#build-a-tree-from-elements) marks terminal-only |
| A [WSL session](/docs/en/desktop-wsl) in the Desktop app | No, because plugins aren't available in WSL sessions | No |
| An [SSH session](/docs/en/desktop-ssh) in the Desktop app, for a mod installed only on your computer | No, because Desktop doesn't copy its hooks to the remote machine | No |
| The VS Code extension's chat panel | Yes | Yes, with the extension versions and limits in [Draw in the VS Code extension](/docs/en/plugins/mods/interface#draw-in-the-vs-code-extension) |
| `claude -p` and the [Agent SDK](/docs/en/agent-sdk/overview) | Yes | No |
| [Remote Control](/docs/en/remote-control) from claude.ai or the mobile app | Yes, in the session on your machine | In the terminal on your machine |
| A [cloud session](/docs/en/claude-code-on-the-web) | Yes, for a plugin that [reaches the cloud session](/docs/en/cloud-environments#what-carries-over-from-your-setup) | Yes, in the Desktop app and at claude.ai/code, for sessions you start from either one or with [`claude --cloud`](/docs/en/claude-code-on-the-web#from-terminal-to-cloud). `Image`, `Client`, and terminal-only [elements](/docs/en/plugins/mods/interface#build-a-tree-from-elements) don't appear. |

To see what a mod draws in a [self-hosted environment](/docs/en/self-hosted-environments), run Claude Code v2.1.326 or later in that environment. If your organization uses the [unified HIPAA configuration](/docs/en/hipaa-setup#cloud-sessions-and-remote-control-under-the-hipaa-configuration), cloud sessions don't show what mods draw.

## Control mods for your organization

Administrators decide whether mods run and which ones, through [managed settings](/docs/en/managed-settings). [Manage mods for your organization](/docs/en/plugins/mods/admin) covers what happens by default, how to review a mod, and how to enforce a policy with a mod of your own.

## Compare mods, settings hooks, skills, and MCP servers

Mods, settings hooks, skills, and MCP servers overlap. This table shows what each one is and when to pick it.

| | Mod | Settings hook | Skill | MCP server |
| :- | :- | :- | :- | :- |
| What it is | Functions in a plugin that Claude Code calls in its own process | A shell command, HTTP request, or prompt that Claude Code runs on a lifecycle event | A `SKILL.md` file of instructions Claude reads | An external process or service that gives Claude tools |
| What it can change | Tool calls, prompts, commands, turns, and what the interface draws | Whether a tool call or prompt goes ahead, a tool call's arguments and result, and context added for Claude | What Claude knows and does | Which tools Claude has |
| Can it draw in the interface | Yes | No | No | No |
| What you write | JavaScript or TypeScript | A script and a `settings.json` entry | Markdown | A server in any language |
| Pick it when | You want a pane, a band above the prompt, a custom command, or to rewrite an event | You want to block, allow, or log an event with a script you already have | You keep pasting the same instructions into chat | Claude needs to reach an external system |

Each of the others has its own page: [Hooks](/docs/en/hooks), [Skills](/docs/en/skills), and [MCP](/docs/en/mcp). A plugin can hold all of them, so a mod can ship in the same plugin as a skill and an MCP server.

## Mods built into Claude Code

Some of Claude Code's own features are mods. To see the ones your session has, run `/plugin` at the Claude Code prompt and go to the **Built-in** tab. Before v2.1.333, use the **Installed** tab. The [`mods active` line](#see-which-mods-a-session-loaded) omits built-in mods.

This table lists some built-in mods by a name you can search for on the **Built-in** tab:

| Name | What it does | Where it's on | How to turn it off |
| :- | :- | :- | :- |
| `cc-plugin-agents-md` | Loads `AGENTS.md` as project instructions | Every session, apart from [the ones that can't read `AGENTS.md`](/docs/en/memory#when-agents-md-support-is-unavailable) | Disable it in `/plugin`, or [choose which instruction files load](/docs/en/memory#choose-which-instruction-files-load) |
| `cc-plugin-diff` | Takes over [`/diff`](/docs/en/interactive-mode#review-changes-with-%2Fdiff) and draws its pane | Interactive terminal sessions | Disable it in `/plugin`. `/diff` stays, and Claude Code's built-in version of the command answers it. |
| `cc-plugin-plan` | Takes over `/plan` and shows Claude's plan in a [sidebar](/docs/en/permission-modes#plan-in-a-sidebar) where you can comment on it | Some terminal sessions in [fullscreen mode](/docs/en/fullscreen) | Disable it in `/plugin` to use plan mode instead |
| `cc-plugin-plugin-authoring` | Gives Claude the [`plugin-authoring` skill](/docs/en/plugins/mods/create#ask-claude-for-a-mod) for writing mods | Unless Anthropic has turned installed mods off remotely | Disable it in `/plugin` |
| `cc-plugin-sec-default` | Guards what your organization manages from the mods a user installs | [Where the guard loads](/docs/en/plugins/mods/admin#know-what-happens-by-default) | You can't. An administrator [sets the order](/docs/en/plugins/mods/admin#install-your-organizations-mods) in managed settings |
| `cc-plugin-telemetry` | Sends the analytics records that some mods log, such as built-in ones | Wherever Claude Code's own analytics are on | Disable it in `/plugin`, which leaves Claude Code's own analytics on. To stop the mod and those analytics, set [`DISABLE_TELEMETRY`](/docs/en/env-vars) |
| `cc-plugin-you-should-know` | [You should know](/docs/en/interactive-mode#you-should-know-suggestions): a side agent shows a note above the prompt when it finds something you might have missed | Off until you [turn it on](/docs/en/interactive-mode#you-should-know-suggestions) | Disable it in `/plugin` |
| `cc-plugin-easel` | Gives Claude a tool for drawing charts. You can also get a chart automatically for MCP results in a supported time-series format, such as a Prometheus range query result | Sessions that meet its [requirements](#check-the-charts-mod-requirements) | Disable it in `/plugin`. To stop only the automatic charts, turn off **Auto charts** in `/config`. |

For a **Built-in** plugin that isn't in the table, [open its details in `/plugin`](/docs/en/plugins/install#manage-installed-plugins) to read what it does.

The settings and flags that stop installed mods, such as `disableAllHooks`, `--bare`, and `--safe-mode`, don't stop built-in mods.

### Check the charts mod requirements

To check for the charts mod, search the **Built-in** tab in `/plugin` for `cc-plugin-easel`. Before v2.1.333, search the **Installed** tab. If you see no match, check requirements such as these:

* **Sign-in**: a claude.ai subscription
* **Version**: Claude Code v2.1.321 or later. Team and Enterprise require v2.1.326 or later.
* **Platform**: macOS or Linux outside WSL

### Read the source of built-in mods

The source of some of these mods is public in the [`mods` directory of the Claude Code repository](https://github.com/anthropics/claude-code/tree/main/mods). Each one is a complete plugin with its hooks module and tests:

* [`diff`](https://github.com/anthropics/claude-code/tree/main/mods/diff): the `/diff` pane, with buttons bound to keyboard actions and scrolling the mod handles itself
* [`agents-md`](https://github.com/anthropics/claude-code/tree/main/mods/agents-md): loads `AGENTS.md` as project instructions, with a [`userConfig`](/docs/en/plugins/components#user-configuration) option
* [`sec-default`](https://github.com/anthropics/claude-code/tree/main/mods/sec-default): the guard described in [Know what happens by default](/docs/en/plugins/mods/admin#know-what-happens-by-default), a model for a mod that enforces policy
* [`telemetry`](https://github.com/anthropics/claude-code/tree/main/mods/telemetry): a model for a mod that [adds a namespace to the mods API](/docs/en/plugins/mods/create#add-a-namespace-to-the-mods-api)

## Next steps

* [Create a mod](/docs/en/plugins/mods/create): build one that counts tool calls, shows the count beside the spinner, and adds a command, and learn the edit and reload loop
* [Draw in the interface](/docs/en/plugins/mods/interface): panes, the band above the prompt, buttons, text fields, and state
* [React to events](/docs/en/plugins/mods/events): tool calls, prompts, turns, and the order mods run in
* [Use the mods API](/docs/en/plugins/mods/api): commands, tools, model calls, timers, and files
* [Test a mod](/docs/en/plugins/mods/test): automated tests that run without a session
* [Troubleshoot a mod](/docs/en/plugins/mods/troubleshoot): the reasons a mod does nothing, and the debug log
* [Manage mods for your organization](/docs/en/plugins/mods/admin): defaults, managed settings, reviewing a mod, and policy mods
* [Mods reference](/docs/en/plugins/mods/reference): where to look up events and methods, and the limits