# Mods reference
Source: https://code.claude.com/docs/en/plugins/mods/reference

Find the type declarations that list every mod event, method, and prop, and look up file layout, which app draws what, and limits.

The [type declarations on GitHub](https://github.com/anthropics/claude-code/blob/main/mods/types/claude-code.d.ts) document the events, mods API methods, and props a [mod](/docs/en/plugins/mods/overview) can use. Start with [how to search the declarations](#look-up), or go to a mod's [files](#files), [render sites by app](#render-sites), or [limits](#limits).

## Look up an event, method, or prop

To look up a name, open the [type declarations on GitHub](https://github.com/anthropics/claude-code/blob/main/mods/types/claude-code.d.ts) and search for the name in one of these forms:

* **An event**: its name in quotes, such as `'tool.call'`. The entry names the type that holds the event's fields, so search for that type next.
* **A hook's `next` argument**: `type Next<`
* **A mods API method**: its namespace, a colon, and a brace, such as `fs: {` for `$.fs.write`. The namespace's methods follow.
* **A [render site's](#render-sites) props**: the site's name and a colon, such as `AbovePrompt:`
* **An element's props**: the element's name and `Props`, such as `ButtonProps`

The comment above an entry says what the event, method, or prop does. If your browser's search misses a name on GitHub, search the [raw file](https://raw.githubusercontent.com/anthropics/claude-code/main/mods/types/claude-code.d.ts).

The GitHub copy can describe a newer or older Claude Code version than you run. For your version's declarations, search the [copy Claude Code writes](/docs/en/plugins/mods/create#get-the-types-for-your-build) into your mod's directory.

## Files

A mod is a plugin directory with these files:

| File | Required | Contents |
| :- | :- | :- |
| `.claude-plugin/plugin.json` | Yes | The plugin [manifest](/docs/en/plugins/manifest-reference). Mods add no required fields. |
| `hooks/hooks.json` | Yes | `modules`: an array with one path, relative to this file, to the hooks module, as in `"modules": ["./register.js"]`. Can also hold [settings hooks](/docs/en/hooks) under `hooks`. |
| The hooks module, such as [`hooks/register.js`](/docs/en/plugins/mods/create#write-a-mod-yourself) | Yes | The mod's entry point. Exports `register(on, options)`. Named `.js`, `.mjs`, `.cjs`, `.jsx`, `.ts`, `.mts`, `.cts`, or `.tsx`. An ES module. |
| [`types/index.d.ts`](/docs/en/plugins/mods/interface#declare-the-values), unless `types` in the manifest names another path | When the mod uses `$.state` or adds a namespace to the mods API | Declares `PluginState` values and any namespace the mod adds. To leave `types` out of the manifest, you need v2.1.299 or later. |
| Files whose names end in `.test.ts` or `.test.tsx` | No | Tests that [`claude plugin test`](/docs/en/plugins/mods/test#write-a-test) runs |

`register` receives `on` and `options`. `options` holds the values of the [`userConfig`](/docs/en/plugins/components#user-configuration) fields the manifest declares, with defaults filled in.

## Telemetry

`telemetry.log` fires when a telemetry record is about to be logged. In your mod, give a telemetry hook the filter `{ to: 'collector' }`, as in `on('telemetry.log', { to: 'collector' }, hook)`. Without the filter, the mod fails `claude plugin validate`.

> [!NOTE]
>
> To run your hook in sessions that load the [built-in guard](/docs/en/plugins/mods/admin#know-what-happens-by-default), such as on a Team or Enterprise login, ask the organization's administrator to [install your mod as theirs](/docs/en/plugins/mods/admin#install-your-organizations-mods). If you or another user installs it instead, the hook [doesn't run in those sessions](/docs/en/plugins/mods/admin#hooks-the-guard-passes-over) on Claude Code v2.1.328 or later.

## Send a changed system prompt section or tool description with `breakPromptCache`

To change a section or a tool description in a running conversation, call `$.ui.invalidate('prompt.section')` or `$.ui.invalidate('tool.describe')` so your hook runs again. Return `{ text, breakPromptCache: true }` or `{ description, breakPromptCache: true }` from it. Without the field, Claude keeps reading the text [saved with the conversation](/docs/en/cli-reference#system-prompt-flags-in-resumed-conversations) for a section or a tool loaded upfront until a new conversation or a [compaction](/docs/en/prompt-caching#compacting-the-conversation).

The changed text reaches Claude on the next turn, and the [prompt cache](/docs/en/prompt-caching) starts over, so that turn is slower and more expensive. The field requires Claude Code v2.1.321 or later. From v2.1.299 until v2.1.321, a running conversation got the changed text on the next turn.

## Send a changed tool list

To change the main conversation's tool list, call `$.ui.invalidate('tool.offer')` and return `{ isOffered, breakPromptCache: true }` from your `tool.offer` hook. The [prompt cache](/docs/en/prompt-caching) then starts over. Requires Claude Code v2.1.331 or later.

## Subagent starts

The `agent.spawn` event fires before an [agent team](/docs/en/agent-teams) teammate starts and before most subagents start. To choose a starting agent's model, call `next({ ...e, model })`. A [fork](/docs/en/sub-agents#fork-the-current-conversation) keeps its parent's model.

### Resumed subagent runs

Your `agent.spawn` hook also runs when a subagent that finished or stopped is about to run again, such as when Claude sends it a message with the [`SendMessage`](/docs/en/sub-agents#resume-subagents) tool. On that event, `e.resume` is `{ agentId }`. If your hook counts subagents, skip the events where `e.resume` is set, so a resumed subagent isn't counted again.

Return `{ deny: reason }` to refuse a resumed run. The run doesn't start, and the subagent stays as it was. When a `SendMessage` call asked for the run, Claude reads `a plugin declined the resume:` followed by your reason as that call's result. If you pass a changed event to `next` for a resumed run, such as a different `model`, Claude Code ignores the change.

> [!NOTE]
>
> The event for a resumed run requires Claude Code v2.1.299 or later. Before v2.1.299, your `agent.spawn` hook didn't run when a subagent resumed. On those versions, to refuse the `SendMessage` calls that resume a subagent, match that tool in a [`tool.call`](/docs/en/plugins/mods/events#guard-or-change-a-tool-call) hook.

## Mods API calls

Most [mods API methods](#mods-api-methods) are also events named for their namespace and method, such as `fs.read`, `model.complete`, or `ui.open`. For an event listed in the `OpEventOf` type in [the types for your build](/docs/en/plugins/mods/create#get-the-types-for-your-build), your hook can return `next(e)`, `{ deny: reason }`, or `{ value }`.

Some of these events also fire for Claude Code's own actions, where `next.origin.plugin` is `engine` and `next.origin.tier` is `core`. Built-in mods' own calls fire them too, so read `next.origin` before you refuse one.

### Fields on Claude Code's own `http.fetch` requests

In an `http.fetch` hook, a [`next.origin`](#the-hook-function) of `{ plugin: 'engine', tier: 'core' }` marks one of Claude Code's own requests, such as a model request, not a mod's `$.http.fetch` call. Where the [built-in guard](/docs/en/plugins/mods/admin#know-what-happens-by-default) is loaded, your hook doesn't get these events unless your mod [counts as your organization's](/docs/en/plugins/mods/admin#install-your-organizations-mods).

On these events, `e.init` and the `value` that `next(e)` resolves to can hold these fields, among others:

| Field | What it means |
| :- | :- |
| `e.init.compress` | Set when Claude Code compresses the body after your hook. `e.init.body` holds the uncompressed body. To send the body uncompressed, call `next({ ...e, init: { ...e.init, compress: undefined } })`. |
| `value.isStreaming` | Set to `true` because Claude Code reads the response body itself, so `value.text` is empty. Read `value.status` and `value.headers` instead. To answer with your own `text`, return a `value` without `isStreaming`. |

These events and fields require Claude Code v2.1.321 or later.

## Skip other mods' hooks with `next.to`

To call `next.to`, your mod has to run in the `prepend` or `append` tier. To see who can put it there, check the scope of [`prependPlugins`](/docs/en/settings-reference#prependplugins) or [`appendPlugins`](/docs/en/settings-reference#appendplugins). The `to` entry under [`type Next<`](#look-up) lists the tiers each one can skip to.

## Namespaces you add

When another mod's hook calls a method on a namespace you added in [`engine.create`](#look-up), your method's `$` calls run in that hook's context until every hook on that event returns. For example, a relative path resolves against that hook's working directory, and `$.prompt.submit` rejects while the turn is waiting on that hook. Calls your method makes after that run in your mod's own context.

## File writes

`$.fs.write` isn't atomic: it replaces the file's content in place, so another process can read a partly written file. Keep data that several sessions change in `$.store`.

## Render sites

A render site is an extension point in Claude Code's interface. Each row is a value of `e.component` in a `ui.render` hook, with the apps that render it. For a site's `e.props`, [search the type declarations](#look-up). For the VS Code extension's version requirements and differences, see [Draw in the VS Code extension](/docs/en/plugins/mods/interface#draw-in-the-vs-code-extension).

| Site | Rendered on |
| :- | :- |
| [`Pane`](/docs/en/plugins/mods/interface#pick-where-to-draw) | Terminal, Desktop, VS Code |
| [`AbovePrompt`](/docs/en/plugins/mods/interface#pick-where-to-draw) | Terminal, Desktop, VS Code |
| `AbovePromptList`, the stack of `AbovePrompt` rows | Terminal, Desktop, VS Code. Requires Claude Code v2.1.323 or later. |
| `BesidePrompt`, a cell to the right of the prompt | Terminal in [fullscreen rendering](/docs/en/fullscreen), Desktop. Requires Claude Code v2.1.331 or later. |
| `Underlay`, a layer visible only where the interface is blank | Terminal in fullscreen rendering. Requires Claude Code v2.1.331 or later. |
| `BesidePromptList` and `UnderlayList`, the order of the `BesidePrompt` cells and `Underlay` layers | The same apps as the site it orders. Requires Claude Code v2.1.331 or later. |
| [`Placed`](/docs/en/plugins/mods/interface#place-a-row-in-the-transcript) | Terminal |
| [`Backdrop`](/docs/en/plugins/mods/interface#put-a-backdrop-behind-the-conversation) | Desktop |
| `UserMessage` | Terminal, Desktop, VS Code |
| `AssistantMessage` | Terminal, Desktop, VS Code |
| `ToolUse`, `ToolResult`, `ToolGroup` | Terminal, Desktop, VS Code |
| `CommandOutput` | Terminal, Desktop, VS Code. VS Code requires v2.1.333 or later of the extension. |
| [`AskUserQuestion`](/docs/en/plugins/mods/interface#change-what-claude-code-already-draws) | Terminal, Desktop, VS Code |
| `Ask`, the area above a tool's permission prompt | Terminal. Requires Claude Code v2.1.333 or later. |
| `ToolProgress` | Terminal |
| [`Spinner`](/docs/en/plugins/mods/interface#change-what-claude-code-already-draws) | Terminal, Desktop, VS Code |
| `TurnDuration` | Terminal |
| `InfoNotice` | Terminal |
| `SessionMode` | Terminal, Desktop |
| `PromptHint` | Terminal, Desktop |
| `AgentRow` | Terminal and VS Code's [Focus view](/docs/en/vs-code#extension-settings). Requires v2.1.326 or later of Claude Code or the extension. |

`e.viewport` holds `columns`, `rows`, and `isFullscreen`. In the terminal and the Desktop app, it's absent until the app has measured its window. There, its `rows` is the height of the whole window.

To fit a tree to its site, read these props in the hook:

* **Width of a `Pane` or the band**: draw to `e.props.bodyColumns`
* **Height of a `Pane` beside the transcript**: where `e.props.placement` is `'dock'`, `e.props.scroll.bodyRows` is the number of rows the pane has for your tree
* **Height of a `Pane` above the prompt**: where `e.props.placement` is `'inline'`, the pane grows with your tree up to a limit, and `bodyRows` is that limit. To ask for a different limit, see the [`rows` field of `$.ui.open`](/docs/en/plugins/mods/interface#open-a-pane-at-the-right-time).

A tree taller than the pane scrolls as a whole.

## Elements

Elements are the building blocks of a tree a `ui.render` hook returns. For the main elements and the apps that draw them, see [Build a tree from elements](/docs/en/plugins/mods/interface#build-a-tree-from-elements). For an element's props, [search the type declarations](#look-up).

### Buttons with children in the Desktop app and VS Code

For a `Button` with a `children` prop, the Desktop app and the VS Code extension draw different text:

* **Desktop app**: the children
* **VS Code extension**: the button's `label` prop, in place of the children

In both apps, a screen reader announces the button by its `label` prop, so set `label` to text that works as the button's name. If you don't set it, `label` defaults to the text inside the children. A `Button` with children other than a single string requires Claude Code v2.1.295 or later.

### Props the VS Code extension ignores

The VS Code extension ignores some element props and draws the element as if you had left them out:

* **`Box`**: `position` with its `top`, `left`, `right`, and `bottom`, `alignSelf`, `borderDimColor`, and `hover`
* **`Text`**: `size`, `mono`, `tabular`, and `hover`
* **`Button`**: `hotkey`, `plain`, `autoFocus`, `action`, and `hover`, so the user presses a button there with a click, or with Enter once it has focus. The extension also ignores `variant` and `role`.
* **`Code`**: `language`, `path`, `startLine`, `format`, and `wrap`, so code draws without colors or line numbers, and a `format: 'diff'` block shows the diff's raw text
* **`Input` and `Select`**: `autoFocus`, and `rows` on an `Input`
* **`Svg`**: `isInteractive`

The terminal also ignores `size`, `mono`, and `tabular` on a `Text`.

### `Box` border styles

To draw a border around a `Box`, set its `borderStyle` to one of these names, as in `borderStyle: 'round'`. Each row says what the terminal draws for that name and shows the top edge of the border.

| `borderStyle` | What the terminal draws | Top edge |
| :- | :- | :- |
| `'single'` | Thin lines with square corners | `┌──┐` |
| `'double'` | Double lines | `╔══╗` |
| `'round'` | Thin lines with rounded corners | `╭──╮` |
| `'bold'` | Thick lines | `┏━━┓` |
| `'singleDouble'` | Thin lines on the top and bottom, double lines on the sides | `╓──╖` |
| `'doubleSingle'` | Double lines on the top and bottom, thin lines on the sides | `╒══╕` |
| `'classic'` | The ASCII characters `+`, `-`, and `\|` | `+--+` |
| `'arrow'` | Arrows that point into the `Box` | `↘↓↓↙` |
| `'dashed'` | Dashed lines with blank corners | `╌╌` |
| `'quote'` | A bar, `▎`, down the left side and blank cells on the other three sides | Blank |

A `Box` whose `borderStyle` names anything else, such as `'rounded'`, draws with no border.

## Limits

Hooks and mods API calls run under time and size limits. Claude Code skips a hook that exceeds a time limit. A tree over the nesting, element, `Raster` cell, or `Image` byte limit [isn't drawn](/docs/en/plugins/mods/troubleshoot#a-pane-or-band-is-empty).

| Limit | Value |
| :- | :- |
| A hook's own execution time for one event, not counting time inside `next` or a mods API call other than `$.clock.sleep` | 40 seconds on v2.1.339 or later, 10 seconds on earlier versions. 50 milliseconds for a `prompt.edit` hook. |
| Combined execution time of all `ui.key` hooks for one key press, mods API calls included | 50 milliseconds. The `ui.key` event requires Claude Code v2.1.333 or later. |
| A `.catch` handler's execution time | 15 seconds on v2.1.339 or later, 1 second on earlier versions |
| Time a `ui.render` or `plugin.register` hook waits on mods API calls for one event | 30 seconds for `ui.render`. 10 seconds for `plugin.register`, not counting `$.ui.ask`. The `ui.render` limit and the `$.ui.ask` exemption require Claude Code v2.1.326 or later. |
| All `session.end` hooks together | As long as the [SessionEnd hook budget](/docs/en/hooks#sessionend-input), 1.5 seconds unless you change it, counted from when your settings `SessionEnd` hooks finish |
| `$.process.run` timeout | 30 seconds by default, 10 minutes at most |
| `$.process.run` `stdout` and `stderr` | 4 MiB each. `isStdoutTruncated` or `isStderrTruncated` is `true` when one was cut. |
| `$.model.complete` `maxTokens` | 1024 by default, up to 64,000 or the model's output limit |
| `$.fs.read` and `$.fs.write` | 4 MiB for one file. On v2.1.326 or later, read a larger file in parts with `$.fs.read(path, { offset, length })`, both in bytes. |
| A `$.http.fetch` request body | 4 MiB, counted in characters. A call with a larger body rejects. |
| A `$.http.fetch` response body | 4 MiB. `text` holds the first 4 MiB and the rest isn't read. When the `Content-Length` header declares more, the call rejects instead, with a reason that ends `is over the 4194304-byte limit`. The call ignores that header on a 204, 205, or 304 response, and when its last request after any redirects uses `HEAD`. The `HEAD` case requires Claude Code v2.1.296 or later, and the others v2.1.299 or later. |
| One `$.http.fetch` call, redirects and body included | 30 seconds |
| Redirects one `$.http.fetch` call follows | 5 |
| A hook's `drop` reason or `config.set` `deny` reason | 4,096 characters. The end of a longer reason is cut, and the drop or deny still applies. The cut requires Claude Code v2.1.292 or later, and on earlier versions the hook [fails](/docs/en/plugins/mods/events#handle-a-hook-that-fails) instead. |
| All mods' elements [above the question dialog](/docs/en/plugins/mods/interface#change-what-claude-code-already-draws) | 12 rows in the terminal and 48 in the Desktop app or the VS Code extension, counted at a 40-column width. Over the limit, the dialog appears without your elements. |
| Timeout for a call to a method another mod added in its [`engine.create`](#namespaces-you-add) hook, except async generator methods | At least 10 seconds. A call that times out rejects with a reason that ends `did not answer within <n>ms`, where `<n>` is the limit. |
| Text in one tree | The first 100,000 characters are drawn |
| A `Code`'s `language` or `path`, a `Select` option's `value`, or a `Client`'s `module` | 10,000 characters. If one is longer, the `ui.render` hook that returned it [fails](/docs/en/plugins/mods/events#handle-a-hook-that-fails). |
| A `Link`'s `href` | 2,048 characters. If it's longer, the `ui.render` hook that returned it [fails](/docs/en/plugins/mods/events#handle-a-hook-that-fails). |
| Nesting depth of one tree | 32 levels below the root element |
| Depth and size of a tree counted with its prop values | Claude Code refuses anything `nested more than 100 lists and objects deep` or with `more than 1000000 values once written out`. Requires Claude Code v2.1.326 or later. |
| Elements and text children in one tree | 20,000 |
| `Raster` cells in one tree, each `Raster`'s `columns` times its `rows` | 262,144 |
| One `Raster` | 512 columns and 256 rows |
| One `Image` | 255 columns and 255 rows |
| One `Svg`'s `source` | 131,072 characters |
| The rows above the prompt, stacked | Elements, `Raster` cells, and `Image` bytes add up across the rows, against the limits for one tree |
| PNG or RGBA bytes of all the `Image`s in one tree | 2 MiB |
| `$.store` | 4 MiB of JSON in total |
| `$.session.messages()` | The newest 4,096 entries |
| Text passed to `$.session.redact` | 100,000 characters. A call with longer text rejects. |
| `$.ui.invalidate('ui.render')` redraws | Throttled to 10 a second, or 30 in the terminal for the visible pane, the expanded band, and the hint line under the prompt. Calls that come sooner are coalesced. |
| [`ui.pointer`](/docs/en/plugins/mods/interface#animate-a-backdrop-with-a-shader) clicks | Two a second. The app drops the rest. |
| A [`Shader`](/docs/en/plugins/mods/interface#animate-a-backdrop-with-a-shader)'s `values` | Eight numbers |
| Nested tags in a [backdrop](/docs/en/plugins/mods/interface#put-a-backdrop-behind-the-conversation) `Svg`'s `source` in the Desktop app | 128 levels, counting the root `<svg>`. Quote every attribute value, or tags that aren't nested can count as levels. Past the limit, the `Svg` isn't drawn. |
| Elements in a backdrop `Svg`'s `source` in the Desktop app | 512 filter elements whose names start with `fe`, such as `<feOffset>` or `<feMergeNode>`, and 256 `<pattern>`, `<mask>`, `<clipPath>`, and `<marker>` elements combined. Past either limit, the `Svg` isn't drawn. |
| Deepest level of nested tags times a link count in a backdrop `Svg`'s `source` in the Desktop app | 4,096, counting the root `<svg>` as a level. The link count is the total of `<use>`, `<pattern>`, `<mask>`, `<clipPath>`, and `<marker>` elements, capped at the number of `id` attributes. Past the limit, the `Svg` isn't drawn. |
| `$.ui.toast` | Shown for 4 seconds unless you pass `{ timeoutMs }`. In the [classic renderer](/docs/en/fullscreen#enable-fullscreen-rendering), a mod's newer toast can [take the place of its older one](/docs/en/plugins/mods/troubleshoot#a-toast-doesn’t-appear) that's showing or waiting to show. |
| A pane opened without the user asking | Placed from 144 terminal columns, 110 after they've opened it once |
| Rows from `$.ui.place` that one mod has in a conversation at one time | 500. At the limit, a call with a new `id` resolves to `{ isPlaced: false, reason: 'a plugin holds at most 500 placed rows' }`. |
| Nesting depth of a mods API call's arguments | 28,000 levels. Past that, the call rejects with a message ending `nesting deeper than 28000 levels is not supported`. Requires Claude Code v2.1.299 or later. |
| Nesting depth of a changed event passed to `next`, outside `ui.render` and async generator hooks such as one on `turn.step` | 28,000 levels. Past that, `next` rejects with a message ending `nesting deeper than 28000 levels is not supported`. Requires Claude Code v2.1.299 or later. |
| Nesting depth of a hook's return value, outside `ui.render`, `ui.resolve`, and async generator hooks | 28,000 levels. Past that, the hook's result is refused, and [the notice that reports it](/docs/en/plugins/mods/troubleshoot#find-out-why-a-mod-does-nothing) includes `nesting deeper than 28000 levels is not supported`. Requires Claude Code v2.1.299 or later. |
| Scopes, such as functions, blocks, and loops, nested inside one another in one file of a hooks module | 2,000 |
| Command, tool, subagent type, and pane names, the `id` of a placed row, and the `scene` of a backdrop | Letters, digits, `_`, and `-`, up to 64 characters |
| One `claude plugin test` test | 5 seconds unless the test sets `timeoutMs` |

## Related resources

* [React to events](/docs/en/plugins/mods/events) and [Draw in the interface](/docs/en/plugins/mods/interface): examples of the common events and elements
* [Manage mods for your organization](/docs/en/plugins/mods/admin): the managed settings that control mods
* [Plugin and skill settings](/docs/en/settings-reference#plugins-and-skills): scope and type for keys such as `prependPlugins` and `pluginConfigs`
* [Environment variables](/docs/en/env-vars): variables such as `CLAUDE_CODE_PLUGIN_DIRS` and `CLAUDE_CODE_PLUGIN_DIR_WATCH`
* [Plugin CLI reference](/docs/en/plugins/cli-reference): commands such as `claude plugin validate` and `claude plugin test`