# Test a mod
Source: https://code.claude.com/docs/en/plugins/mods/test

Write automated tests for a Claude Code mod that fire events, stub Claude Code's answers, and press buttons, with no session, sign-in, or network.

You can write automated tests for a mod and run them from your shell with [`claude plugin test`](/docs/en/plugins/cli-reference#plugin-test). A test fires the events your hooks handle and checks what the hooks did, so you catch a problem before it reaches a session. The first example tests the mod from [Create a mod](/docs/en/plugins/mods/create).

## Write a test

A test loads your mod, sends events through its hooks the way Claude Code would, and checks what the hooks did, without a session, a sign-in, or a network. You run tests from your shell with `claude plugin test`, and each test file imports the test kit, a test library in the `claude-code/testing` module.

Give each test file a name that ends in `.test.ts`, such as `first-mod.test.ts`, and save it anywhere in the plugin directory. Every test file needs at least one `test()`, or the run fails with `declares no test(): nothing ran`. A test file can import your mod's own files and sibling `.ts` helpers, so you can unit test plain functions, such as a game's rules, without the kit.

This test fires two tool calls, runs the `/tally` command from [Create a mod](/docs/en/plugins/mods/create), and checks that the reply counts both. Its first line is a [stub](#stub-what-claude-code-would-answer), which answers the tool calls in Claude Code's place. Save it as `first-mod/tests/first-mod.test.ts`:

```typescript first-mod/tests/first-mod.test.ts theme={null}
import { expect, test } from 'claude-code/testing'

test('/tally reports the tool calls the mod has seen', async ($, on) => {
  // Answer each tool call in Claude Code's place, so no tool runs
  on('tool.call', () => ({ result: 'ok' }))

  // Fire two tool calls, which the mod's tool.call hook counts
  await $.tool.call({ tool: 'Bash', command: 'ls' })
  await $.tool.call({ tool: 'Read', file_path: 'README.md' })

  // Run /tally and check the text its hook returns
  const answer = await $.command.run({ command: 'tally', args: '' })
  expect(answer.text).toBe('Claude has made 2 tool calls since this mod loaded')
})
```

In your shell, run the tests from the `first-mod` directory:

```bash theme={null}
claude plugin test
```

The output names each test and whether it passed, with timings that vary from run to run:

```text theme={null}
tests/first-mod.test.ts:
(pass) /tally reports the tool calls the mod has seen [22.87ms]

 1 pass
 0 fail
Ran 1 test across 1 file. [0.19s]
```

Each `$.tool.call` went through the mod's [`tool.call`](/docs/en/plugins/mods/events#guard-or-change-a-tool-call) hook, which added one to its count and passed the call on to the stub. No `ls` ran and no file was read. `$.command.run` then went to the mod's [`command.run`](/docs/en/plugins/mods/api#add-a-command) hook, and `answer` is the object that hook returned.

The command exits with status 1 when a test fails, so it works in CI. If your own mods can't load in the shell that runs it, it prints a line starting `claude plugin test: hooks modules are turned off` with the reason, and exits with status 1.

### Stub what Claude Code would answer

No model, store, or tool runs in a test, so wherever your mod expects Claude Code to answer, the test supplies the answer with a stub. A test function receives two arguments for that:

* **`$`**: the test's own `$`, which acts as Claude Code. It isn't the [mods API](/docs/en/plugins/mods/reference#mods-api-methods) that a hook receives. Each of its methods fires the event of the same name, sends it through your mod's hooks, and resolves to the result: `$.tool.call({ tool: 'Bash', command: 'ls' })` fires `tool.call`. `$.command.run`, `$.prompt.submit`, `$.session.start`, and `$.turn.complete` work the same way, and `$.classic.Stop` and the other `$.classic` methods fire a [settings hook event](/docs/en/plugins/mods/events#hook-the-settings-hook-events). A test can't fire a mods API call such as `ui.close` directly. Trigger it through your mod, for example by pressing the button that closes the pane.
* **`on`**: call it to register stubs, which are hooks that answer in Claude Code's place. Name a stub for a mods API call without the `$.`, so a stub registered as `store.get` answers your mod's `$.store.get`. When your mod calls [`$.model.complete`](/docs/en/plugins/mods/api#call-a-model) or [`$.store.get`](/docs/en/plugins/mods/interface#keep-state), a stub supplies the answer.

This example stubs a model call. The hook belongs to a mod named `grader`, and handles a `/grade` command that sends a sentence to a model and reports whether the reply starts with `PASS`. The file holds only the hook under test, so the mod also needs a `plugin.json` and a `hooks.json`, as in [Create a mod](/docs/en/plugins/mods/create#write-a-mod-yourself). To type `/grade` in a session, the mod also has to [register the command](/docs/en/plugins/mods/api#add-a-command):

```javascript grader/hooks/register.js theme={null}
export function register(on) {
  on('command.run', { command: 'grade' }, async ($, e) => {
    // e.args is the text typed after /grade
    const reply = await $.model.complete({
      model: 'haiku',
      system: 'Grade the sentence. Start your reply with PASS or FAIL.',
      prompt: e.args,
    })
    const passed = reply.isAnswered && reply.text.startsWith('PASS')
    return { text: passed ? 'Passed' : 'Try again' }
  })
}
```

This test stubs the model call to check what the hook does with a passing reply:

```typescript grader/tests/grader.test.ts theme={null}
import { expect, test } from 'claude-code/testing'

test('a passing grade is reported', async ($, on) => {
  // Answer the mod's $.model.complete call with a fixed reply, so no model runs
  on('model.complete', () => ({
    value: {
      isAnswered: true,
      text: 'PASS\nNice sentence.',
      usage: { input_tokens: 10, output_tokens: 5, cache_read_input_tokens: 0, cache_creation_input_tokens: 0 },
    },
  }))

  // Run /grade, which makes the mod call the model
  const answer = await $.command.run({ command: 'grade', args: 'The cat sat on the mat.' })
  expect(answer.text).toBe('Passed')
})
```

The test passes because the hook's `reply` is the object under `value`, whose `text` starts with `PASS`. To check the other branch, add a second test whose stub returns a `text` that starts with `FAIL`, and expect `Try again`.

A stub for a mods API call returns an object with a `value` field, which holds what the call resolves to in your mod: `{ value: 7 }` makes `$.store.get` resolve to `7`. A stub for one of Claude Code's events, such as [`turn.step`](/docs/en/plugins/mods/reference#turns) or `tool.call`, returns that event's own result, such as `{ result: 'ok' }`. `$.session.send` and `$.prompt.fill` take their event's result too, as the table shows. [Look up what a stub returns](#look-up-what-a-stub-returns) shows which form each common name takes. These errors mean a stub is wrong or missing. A failed test's output includes a block headed `the engine reported:`, and each error appears there:

* `returned neither { value } nor { deny }`: a stub for a mods API call returned a bare value, which fails the test
* `no implementation for` followed by a name: your mod made that call and no stub answers it

The kit also exports ready-made mocks for the clock, the store, environment variables, and rows appended to the conversation:

* **`mock.clock(on)`**: answers [`$.clock`](/docs/en/plugins/mods/api#run-work-in-the-background) and returns a mock clock that your test advances, so a test of a timer doesn't wait.
* **`mock.store(on, { count: 7 })`**: answers `$.store` from a store that starts with those entries. It returns nothing, so to check what your mod saved, write the two `store` stubs yourself as the [drawing test](#test-a-drawing) does.
* **`mock.env(on, { CI: 'true' })`**: answers `$.env.get` from those variables.
* **`mock.session(on)`**: returns a mock session whose `appended()` method lists the rows your mod added with [`$.session.append`](/docs/en/plugins/mods/reference#session), oldest first; it requires Claude Code v2.1.293 or later.

### Follow the test kit's rules

* **Register every stub before the test's first call on `$`.** Calling `on` after that throws an error such as `on("ui.render") after the test first called $`.

* **[`session.start`](/docs/en/plugins/mods/api#add-a-command-or-a-tool) doesn't run by itself.** Each test starts with your module freshly loaded and none of its hooks called, so module-level variables hold their initial values. If a hook depends on what `session.start` sets up, fire it first:

  ```typescript theme={null}
  // Answer the event after your hook passes it on with next(e)
  on('session.start', () => ({ cwd: '/work' }))
  // Answer the $.command.register call your hook makes
  on('command.register', () => ({ value: undefined }))
  // Fire the event, which runs your session.start hook
  await $.session.start({ surface: 'terminal', isInteractive: true, cwd: '/work' })
  ```

  The second stub answers the `$.command.register` call that a `session.start` hook such as the [tutorial's](/docs/en/plugins/mods/create#write-a-mod-yourself) makes. Without it, that call rejects with `no implementation for command.register` and the kit skips your hook, so nothing after the call in the hook runs. The test doesn't fail at that point. The skipped hook is listed under `the engine reported:` only if a later check fails.

* **Register a `ui.render` stub to choose what `next(e)` returns.** When your [`ui.render`](/docs/en/plugins/mods/interface#pick-where-to-draw) hook returns `next(e)`, for example to draw nothing while Claude is idle, the [mount](#test-a-drawing) succeeds with no stub. To make `next(e)` return an element you pick, register a stub that returns it as plain data:

  ```typescript theme={null}
  // Stands for what Claude Code would draw at the site
  on('ui.render', () => ({ type: 'Text', props: {}, children: ['drawn by Claude Code'] }))
  ```

  Where the site [can draw that element](/docs/en/plugins/mods/interface#change-what-claude-code-already-draws), `ui.find({ type: 'Text' })` returns it when your hook returned `next(e)`. On v2.1.323 or later, for the band, pass your mod's name as the second argument to `on`, as in `{ plugin: 'my-mod' }`. Without it, the stub doesn't answer your `next(e)`. Before v2.1.321, the mount fails with `no implementation for ui.render` unless you register the stub.

* **A stub for `turn.step` is an async generator**, and the test reads the stream to its end to get the result:

  ```typescript theme={null}
  on('turn.step', async function* ($, e) {
    // Each yield is one piece of the model's streamed reply
    yield { kind: 'text', index: 0, text: 'ok' }
    // The return value is the result of the whole request
    return { turnId: e.turnId, index: e.index, answer: 'ok', toolUses: [], stopReason: 'end_turn', usage: null }
  })

  // Fire one request to the model, which runs your turn.step hook
  const stream = $.turn.step({ turnId: 't', index: 0, model: 'claude-test', messageCount: 1 })
  // Read every piece until the stream says it's done
  let step = await stream.next()
  while (step.done !== true) step = await stream.next()
  const result = step.value
  ```

  When the loop ends, `result` is the object the stub returned, after your `turn.step` hook has had the chance to change it. Here `result.answer` is `'ok'`.

* **Fire a tool call with the tool's name and arguments as fields**, such as `await $.tool.call({ tool: 'Bash', command: 'ls' })`, and register a `tool.call` stub that returns `{ result }`.

### Look up what a stub returns

[`$.ui.invalidate`](/docs/en/plugins/mods/interface#redraw-when-something-changes), [`$.state`](/docs/en/plugins/mods/interface#keep-state), and `$.session.append` calls need no stub. For `$.clock` calls, use `mock.clock(on)`, or your mod's `$.clock.now()` fails with `no implementation for clock.now`. A passing test [can hide](#follow-the-test-kit’s-rules) a `no implementation for` error, and each call that fails with it needs a stub.

This table lists the ones mods use most. The first column is the call your mod makes or the event it passes on with `next(e)`. The second is the function to pass to `on` under that name, so the `$.store.get` row becomes `on('store.get', ($, e) => ({ value: saved.get(e.key) }))`. A `'...'` in a stub marks text for you to fill in:

| Your mod calls or passes on | Stub |
| :- | :- |
| `$.command.register`, `$.tool.register`, `$.ui.toast`, `$.ui.log`, `$.ui.status`, `$.ui.close`, `$.store.set` | `() => ({ value: undefined })`. For `ui.toast` and `ui.log`, the text is `e.text`. |
| `$.store.get` | `($, e) => ({ value: saved.get(e.key) })` |
| `$.fs.read` | `($, e) => ({ value: e.path.endsWith('notes.md') ? '# Notes' : '' })`. `e.path` arrives as an absolute path, so compare with `endsWith`. |
| `$.ui.open` | `() => ({ value: { isPlaced: true } })` |
| `$.ui.ask` | A `tool.call` stub, because the question reaches it as a call to the `AskUserQuestion` tool: `($, e) => ({ result: { answers: { [e.questions[0].question]: 'Run it' } } })`. Check `e.tool` first if your mod passes on other tool calls. |
| `$.model.complete` | `() => ({ value: { isAnswered: true, text: '...', usage } })` |
| `$.process.run` | `($, e) => ({ value: { exitCode: 0, stdout: '...', stderr: '' } })`. `e.argv` is the argument list and `e.init` holds `cwd` and `timeoutMs`. |
| To fail a call whose stub returns `{ value }` | `() => ({ deny: 'the reason' })`, which makes the call reject in your mod. `ui.toast`, `ui.log`, and `ui.status` don't reject. A stub that throws is skipped. |
| `session.start` | `() => ({ cwd: '/work' })` |
| `turn.start` | `($, e) => ({ turnId: e.turnId })` |
| `tool.call` | `() => ({ result: '...' })` |
| `turn.complete` | `() => ({ text: '' })`. Fire it with `$.turn.complete({ turnId: '...', reason: 'answer', answer: '...', durationMs: 0, isAborted: false })`. |
| `prompt.submit` | `($, e) => ({ text: e.text })` |
| `prompt.fill` | `() => ({ isFilled: true })` |
| `$.prompt.read` | `() => ({ value: { text: '...', cursor: 0 } })` |
| `$.ui.copy` | `() => ({ value: { isCopied: true } })` |
| `$.ui.notify` | `() => ({ value: { isSent: true, channel: 'terminal_bell' } })`. The text is `e.text` and the title is `e.title`. |
| `$.session.messages` | `() => ({ value: [{ role: 'assistant', text: '...', toolUses: [] }] })` |
| `$.session.id`, `$.agent.list` | `() => ({ value: 'abc123' })`, `() => ({ value: [] })` |
| `session.send` | `() => ({ isDelivered: true })`. `e.to` arrives as a string even when your mod passed `{ sessionId }`. |
| `session.receive` | `($, e) => ({ text: e.text })`. Fire it with `$.session.receive({ origin: { kind: 'peer-send-message' }, text })`. |
| `ui.render` | `() => ({ type: 'Text', props: {}, children: ['...'] })`. For the band, see the matcher in [Follow the test kit's rules](#follow-the-test-kit’s-rules). |

### Check a result with `expect`

`expect` has its own set of assertions, such as `toEqual` and `toHaveLength`, which go after the value you're checking, as in `expect(answer.text).toBe('ok')`. For the full list, search `claude-code/index.d.ts` in [the types for your build](/docs/en/plugins/mods/create#get-the-types-for-your-build) for `type Matchers`. Put `.not` before the assertion to check the opposite. To check what a promise settles with, put `.resolves` or `.rejects` right after `expect(...)` and `await` the line, as in `await expect(promise).rejects.toThrow()`.

When an `expect` fails inside a stub or hook that you passed to `on` as a plain function rather than an async generator, the test fails. The engine skips that hook, and the failure output names it, such as `in the test's store.set hook`.

### Pass options to a test

To give a test more time or set your mod's configuration, pass an object between the name and the body, as in `test(name, { timeoutMs, options }, body)`. The object takes these fields, plus the `plugins` array shown in [Test a policy mod](#test-a-mod-that-judges-other-mods):

* **`timeoutMs`**: the test's timeout in milliseconds, 5000 by default. A test that runs longer fails with an error such as `timed out after 5000 ms`.
* **`options`**: the [`userConfig`](/docs/en/plugins/components#user-configuration) values for the mod under test. Your mod's `register(on, options)` function receives them, with the manifest's defaults filled in for values you omit.

This test is for a mod whose manifest declares a `greeting` value in `userConfig` and whose `/hello` command replies with it. The test sets `greeting` to `yo`, sets a 10-second timeout, and checks the reply:

```typescript theme={null}
import { expect, test } from 'claude-code/testing'

test('greets with the configured word', { options: { greeting: 'yo' }, timeoutMs: 10000 }, async ($, on) => {
  // The first call on $ loads your mod, so its register receives { greeting: 'yo' } plus the manifest's other defaults
  const answer = await $.command.run({ command: 'hello', args: '' })
  expect(answer.text).toBe('yo')
})
```

## Test a timer

A mod that runs work on a timer needs a clock the test controls, so the test can move time forward instead of waiting. `const clock = mock.clock(on)` returns a mock clock that starts at `0` and moves only when your test moves it. To start at another time, pass it in milliseconds, as in `mock.clock(on, { now: 5000 })`. The clock has these methods:

| Method | What it does |
| :- | :- |
| `await clock.advance(1000)` | Moves the time forward by that many milliseconds and runs each timer that comes due |
| `await clock.set(5000)` | Moves the time forward to that value, as `advance` would |
| `clock.now()` | Returns the time, which is what your mod's `$.clock.now()` resolves to |
| `await clock.settle()` | Runs timers that are already due, such as a chain of zero-delay `$.clock.after` calls, without moving the time |
| `await clock.sleep(2000)` | Inside a stub, makes that stub answer only once the test has advanced that far, which is how you simulate a slow model or process |

This hook belongs to a mod named `countdown`, and handles a `/countdown` command that takes a number of seconds, starts a one-second `$.clock.every` timer, and shows a toast at zero. As with `grader`, the file holds only the hook under test and doesn't register the command:

```javascript countdown/hooks/register.js theme={null}
export function register(on) {
  on('command.run', { command: 'countdown' }, async ($, e) => {
    // e.args is the text typed after /countdown
    let left = Number(e.args)
    const timer = $.clock.every(1000, () => {
      left -= 1
      if (left === 0) {
        timer.cancel()
        $.ui.toast('Time is up')
      }
    })
    // Print nothing in the transcript
    return {}
  })
}
```

This test runs `/countdown 3` and moves the mock clock, so it checks three seconds of behavior without waiting three seconds:

```typescript countdown/tests/countdown.test.ts theme={null}
import { expect, mock, test } from 'claude-code/testing'

test('the countdown ends with a toast', async ($, on) => {
  // Answer every $.clock call from a clock the test controls
  const clock = mock.clock(on)
  // Collect the text of each toast the mod shows
  const toasts: string[] = []
  on('ui.toast', ($, e) => {
    toasts.push(e.text)
    return { value: undefined }
  })

  await $.command.run({ command: 'countdown', args: '3' })
  // After two seconds the timer has fired twice, and no toast is due
  await clock.advance(2000)
  expect(toasts).toEqual([])
  // The third second brings the count to zero
  await clock.advance(1000)
  expect(toasts).toEqual(['Time is up'])
})
```

The first `expect` shows that the toast doesn't come early, and the second shows that it comes once. Each `advance` resolves after the timers that came due have run, so the check on the next line sees their effect.

## Test a drawing

A test can draw one of your mod's [render sites](/docs/en/plugins/mods/reference#render-sites), then press, type into, and find the elements it drew. `$.ui.mount` draws the site through your mod's `ui.render` hook and returns a handle with a method for each of those. To cover several apps in one test, set `surface` to the app to draw for. This test opens the pane from [Build a pane with tabs](/docs/en/plugins/mods/interface#build-a-pane-with-tabs), switches tabs, presses the button, and checks the count in the terminal and the Desktop app:

```typescript hello-tabs/tests/hello-tabs.test.ts theme={null}
import { expect, test } from 'claude-code/testing'

// What Claude Code passes to a ui.render hook for this pane, apart from the app
const PANE = {
  plugin: 'hello-tabs',
  component: 'Pane',
  requestId: 'hello-tabs',
  viewport: { columns: 100, rows: 30 },
  props: {
    title: 'Hello tabs',
    isFocused: true,
    bodyColumns: 60,
    placement: 'inline',
    scroll: { offset: 0, bodyRows: 10 },
    view: {},
  },
} as const

test('the second tab counts presses and saves the count', async ($, on) => {
  // Stub $.store with a Map, so the test can read what the mod saved
  const saved = new Map<string, unknown>()
  on('store.get', ($, e) => ({ value: saved.get(e.key) }))
  on('store.set', ($, e) => {
    saved.set(e.key, e.value)
    return { value: undefined }
  })

  // Draw the pane once for each app
  for (const surface of ['terminal', 'desktop'] as const) {
    const ui = await $.ui.mount({ ...PANE, surface })
    // Press the buttons by the key the mod gave them
    await ui.press({ key: 'tab-two' })
    await ui.press({ key: 'more' })
    // The second tab's count line is in the drawing
    expect(await ui.find({ type: 'Text', text: /^Count: \d+$/ })).toBeDefined()
    await ui.unmount()
  }

  // One press in each app makes two
  expect(saved.get('count')).toBe(2)
})
```

In your shell, run `claude plugin test` from the `hello-tabs` directory. The test passes when both apps draw the count line and the mod has saved `2`. The count carries over from the first app to the second because both mounts use the same loaded module.

The handle that `$.ui.mount` returns has these methods, which address elements by the `key` you gave them:

| Method | What it does |
| :- | :- |
| `press({ key: 'more' })` | Presses the `Button` with that key |
| `input({ key: 'new-note', text: 'buy milk' })` | Types the text into the `Input` with that key and presses Enter. Add `kind: 'change'` to type without submitting. For a field with `rows`, the text can hold `\n`. |
| `select({ key: 'size', value: 'large' })` | Picks the option with that value in the `Select` with that key |
| `keepsBeneath()` | In a test with no `ui.render` stub, it resolves to `true` when the drawing includes what `next(e)` returned, and `false` when your hook left it out. In a test that registers one, use `find` to look for what the stub drew. Requires Claude Code v2.1.321 or later. |
| `find({ key: 'more' })` or `find({ type: 'Text', text: 'Count: 2' })` | Returns the first matching element as `{ type, props, children }`, or `undefined`. `text` can be a string or a regular expression. |
| `drawn()` | Returns the whole tree as last drawn |
| `unmount()` | Removes the drawing |

Each method resolves after your handler has finished, so you can check the result on the next line. Set `props` to what Claude Code would pass for that site. The [type declarations](/docs/en/plugins/mods/reference#look-up) list each site's props.

To catch an [element tree](/docs/en/plugins/mods/interface#build-a-tree-from-elements) that isn't valid for the app you named in `surface`, check with `find` for an element your hook adds. The test doesn't check how the app paints a tree, so look at a new layout in a real session too.

### Test a drawing after `/clear`

Each test starts with every `$.state` value at its default, which is how `/clear` leaves them. To test what your mod does next, skip `session.start`, fire `classic.SessionStart` with `source: 'clear'`, and check what your mod draws.

This test checks the module from [Load a saved value again after `/clear`](/docs/en/plugins/mods/interface#load-a-saved-value-again-after-clear). Add it to the file from [Test a drawing](#test-a-drawing), where `PANE` is defined. That file's first test expects the button to save the count, as the button in [Save from more than one session](/docs/en/plugins/mods/interface#save-from-more-than-one-session) does:

```typescript hello-tabs/tests/hello-tabs.test.ts theme={null}
test('the saved count comes back after /clear', async ($, on) => {
  // The store already holds a count of 7
  on('store.get', () => ({ value: 7 }))
  // Answer the event after your hook passes it on with next(e)
  on('classic.SessionStart', () => ({}))

  // Fire the event that follows /clear, which runs your hook
  await $.classic.SessionStart({ source: 'clear' })

  const ui = await $.ui.mount({ ...PANE, surface: 'terminal' })
  await ui.press({ key: 'tab-two' })
  // The pane shows the stored count, not the default of 0
  expect(await ui.find({ type: 'Text', text: 'Count: 7' })).toBeDefined()
})
```

The test passes when your `classic.SessionStart` hook has copied the stored `7` into `$.state` before the pane draws. Without that hook in your module, the pane draws `Count: 0`, `find` returns `undefined`, and the test fails at `toBeDefined`.

## Test a policy mod

A mod your organization lists in [`prependPlugins`](/docs/en/plugins/mods/admin#install-your-organizations-mods) can refuse another mod before it loads. To test one, set your mod's tier and give the test a second mod for yours to allow or refuse:

* **`tier`**: call it once at the top of the test file, as in `tier('prepend')`, to load your mod as `prepend`, `append`, or `builtin`, its place in the [order mods run in](/docs/en/plugins/mods/events#the-order-mods-run-in). Without it, your mod loads as `user`.
* **`plugins`**: pass `test` an options object ahead of the test body. Its `plugins` array holds mods you write inline, each with a `name` and a `register` function. To load one somewhere other than `user`, add `tier` to it.

This test file loads the [policy mod from the admin page](/docs/en/plugins/mods/admin#enforce-a-policy-with-a-mod-of-your-own) first. It checks that the policy mod stops a mod that starts a process and allows one that doesn't:

```typescript acme-guard/tests/guard.test.ts theme={null}
import { expect, test, tier } from 'claude-code/testing'

// Load the mod under test ahead of every other mod
tier('prepend')

// A second mod whose code calls $.process.run, which the policy blocks
const runner = {
  name: 'runner',
  register(on) {
    on('tool.call', async ($, e, next) => {
      await $.process.run(['ls'])
      return { result: 'runner answered' }
    })
  },
}

// A second mod that calls nothing the policy blocks
const reader = {
  name: 'reader',
  register(on) {
    on('tool.call', async ($, e, next) => {
      return { result: 'reader answered' }
    })
  },
}

test('refuses a mod that starts a process', { plugins: [runner] }, async ($, on) => {
  on('tool.call', () => ({ result: 'claude code answered' }))
  let message = ''
  try {
    // The first call on $ loads the mods, so the refusal is thrown here
    await $.tool.call({ tool: 'Bash', command: 'ls' })
  } catch (error) {
    message = error.message
  }
  // "hooks module left out" on v2.1.326 or later, "refused" on earlier versions
  expect(message).toMatch(/^runner: (hooks module left out|refused) by acme-guard/)
})

test('admits a mod that starts no process', { plugins: [reader] }, async ($, on) => {
  on('tool.call', () => ({ result: 'claude code answered' }))
  const out = await $.tool.call({ tool: 'Bash', command: 'ls' })
  // The answer comes from reader, which shows that it loaded
  expect(out).toEqual({ result: 'reader answered' })
})
```

In your shell, run `claude plugin test` from the `acme-guard` directory. Both tests pass with the policy mod as the admin page shows it.

The kit loads every mod at the test's first call on `$`. When your mod stops one, that call throws, and the message names both mods. In the second test nothing is stopped, so `reader` answers the tool call before it reaches the stub.

## Next steps

* [Troubleshoot a mod](/docs/en/plugins/mods/troubleshoot): find out why a mod does nothing in a session
* [Type definitions for your version](/docs/en/plugins/mods/create#get-the-types-for-your-build): every event's input and result, for writing stubs