# Troubleshoot a mod
Source: https://code.claude.com/docs/en/plugins/mods/troubleshoot

Find out why a Claude Code mod does nothing: match the symptom or message to its cause, look up refusal messages, and read the debug log.

When a mod's module or one of its hooks fails, Claude Code skips it and the session continues, so a broken mod can look like one that does nothing. Start by checking what Claude Code read from your mod and where it reports a problem, then find the symptom or message you have.

## Find out why a mod does nothing

When a mod does nothing, check what Claude Code reads from the mod's files, and the line it writes when it skips something. To check the files, in your shell run [`claude plugin validate`](/docs/en/plugins/mods/create#check-what-claude-code-reads-from-your-mod) with the mod's directory, as in `claude plugin validate ./first-mod`. It catches a bad manifest and a module Claude Code can't read, without starting a session.

Claude Code writes one line naming your mod in cases such as a code error that stops it from loading, a skipped hook, or a refusal by another mod. Look for that line in the transcript, the debug log, or stderr, by session type:

* **A session that hot-reloads a plugin directory**: a dim line in the transcript. That's an interactive session you started with `--plugin-dir`, or one where [hot reloading is on](/docs/en/plugins/mods/create#ask-claude-for-a-mod) for mods Claude wrote.
* **Any other interactive session, such as one that runs a mod you installed from a marketplace**: the [debug log](#read-the-debug-log). To get one, start the session with `claude --debug`.
* **A `claude -p` run with `--plugin-dir`**: stderr, in the default text output format. A refusal by another mod goes to the debug log.

## Check whether mods can load

To check whether your setup lets mods load at all, without installing one, run `claude plugin test` in your shell, from a directory that doesn't hold a mod. You don't need a session. The message it prints tells you the state:

| Message includes | What it means |
| :- | :- |
| `no hooks module to load` | Mods can load. The command found no mod to test in this directory. |
| `hooks modules are turned off here` | A setting is blocking your mods: `disableAllHooks` in your own settings, or your organization's policy |
| `hooks modules are turned off in this process: the rollout switch served off` | Anthropic has turned installed mods off remotely. |
| `hooks modules are turned off in this process: the rollout switch was saved off by an earlier session` | The command used a value an earlier session saved, which may be out of date. Start `claude` once to refresh it, then run the command again. |

An organization can also set `allowManagedModsOnly` to allow only its own mods, which this command doesn't report. In that case Claude Code refuses a mod you install, and [a message says why](/docs/en/plugins/mods/troubleshoot#messages-from-the-built-in-guard).

## The mod doesn't load

Nothing the mod adds appears: no command, no drawing, and no change in behavior.

### Your version is too old

See [which version to use and how to check yours](/docs/en/plugins/mods/overview#turn-mods-on-or-off).

### The `mods active` line doesn't name the mod

Nothing the mod adds appears, and the [`mods active` line](/docs/en/plugins/mods/overview#see-which-mods-a-session-loaded) in `/plugin` doesn't name it. The hooks module didn't load. When Claude Code refused it, the debug log has a line that starts with `hooks module`, the mod's name, and `not loaded:`, as in `hooks module first-mod@inline not loaded: disableAllHooks in managed settings` for a mod loaded with `--plugin-dir`.

In the debug log, find the text that follows `not loaded:` and look it up in [Refusal messages](#refusal-messages). If the debug log has no `not loaded:` line for your mod, work through the other entries under [The mod doesn't load](#the-mod-doesn’t-load).

Some settings stop a mod and leave the rest of its plugin working. [Turn mods on or off](/docs/en/plugins/mods/overview#turn-mods-on-or-off) names them.

### A `claude -p` run prints `hooks module not loaded`

The line starts with the mod's name and goes to stderr. The hooks module was refused. A non-interactive run has no transcript, so the message goes to stderr.

Find the text that follows `not loaded:` in the message and look it up in [Refusal messages](#refusal-messages).

### Refusal messages

Each of these follows `hooks module`, the mod's name, and `not loaded:` in the debug log.

| Message starts with | What it means |
| :- | :- |
| `hooks modules are turned off for installed plugins in this process: the rollout switch served off` | Anthropic has turned installed mods off remotely. |
| `hooks modules are turned off for installed plugins in this process: the rollout switch was saved off by an earlier session` | The session used a value an earlier session saved, which may be out of date. Start Claude Code again to refresh it. |
| `hooks modules a person installed wait for the rollout switch in this process` | In a [cloud session](/docs/en/claude-code-on-the-web), your mods are waiting to load, so send another message. If the line includes `could not be read`, or you see `Mods you installed aren't running in this session`, start a new session instead. |
| `disableAllHooks in managed settings` | Your organization turned off hooks from installed plugins |
| `only managed plugins and built-in plugins run` | `allowManagedHooksOnly` is set, or `disableAllHooks` is set in a settings file other than managed settings |
| `installed plugins that are not managed load no hooks module in this mode (--bare)` | You started Claude Code with `--bare` |
| `another plugin of that name loads first` | Another enabled plugin has the same name as your mod and [holds the name](/docs/en/plugins/loading#hooks-when-two-enabled-plugins-share-a-name), so your hooks module doesn't load |

### Messages from the built-in guard

The [built-in guard](/docs/en/plugins/mods/admin#know-what-happens-by-default) can refuse a mod or one of its answers or calls. Some messages name the option your organization's administrator sets to change the rule.

| Message contains | What it means | Where it appears |
| :- | :- | :- |
| `mods are limited to your organization's by policy (allowManagedModsOnly)` | Your organization allows only [its own mods](/docs/en/plugins/mods/admin#install-your-organizations-mods), so yours was refused | The debug log, and the transcript in a [session that hot-reloads a plugin directory](#find-out-why-a-mod-does-nothing) |
| `(allowModsToOverrideDenyRules)` | A hook in your mod, such as [`tool.check`](/docs/en/plugins/mods/events#approve-or-refuse-a-tool-call-before-the-user-is-asked), tried to loosen or reword the decision the message names. That decision stands. Return what `await next(e)` gives you, or a stricter decision. | The transcript and the debug log. In a `claude -p` run, the debug log. |
| `the rules and hooks in your settings could not be checked for this call, so it is refused` | The guard failed while checking a call that a mod approved, so it refused the call | The reason Claude reads for the denied call |
| `is not for plugins outside policy to change` | Your mod tried to change an environment variable the guard refuses. Remove that `$.env.set` call. | The error `$.env.set` throws |
| `would be named as a tool of one of the organization's servers` | One cause is a plugin name that matches one of your organization's MCP server or plugin names. Rename the plugin and update hooks that match the tool's old [full name](/docs/en/plugins/mods/api#add-a-tool). If the error stays, ask an administrator whether [`managed-mcp.json`](/docs/en/managed-mcp#deploy-managed-mcp-json) is readable and valid. | The error `$.tool.register` throws |

### `validate` passes and lists no `hooks` line

`hooks/hooks.json` has no `modules` key, or the key is misspelled.

Add `"modules": ["./register.js"]`.

### `hooks module did not load`

The line starts with the mod's name, then `hooks module did not load:` and a reason, which gives the file and line for a syntax error. Claude Code couldn't load the module, for example because its top-level code threw.

Fix the error the reason names.

If the reason ends with `; the version loaded before is unloaded`, no version of the mod is running now. Once you fix the error, run [`/reload-plugins`](/docs/en/plugins/cli-reference#reload-plugins) in the session to load the mod again. If you installed the mod and didn't write it, ask its author to fix the error.

### `options do not fit plugin.json userConfig`

The line starts with the mod's name, then `hooks module did not load: options do not fit plugin.json userConfig:` and a reason. An option fails validation against its [`userConfig`](/docs/en/plugins/components#user-configuration) field, such as a number above the field's `max`, or a required field has no value.

Set or change the value. The end of the line names its `pluginConfigs` entry in `settings.json`.

### `code nested too deep to scan: more than 2000 scopes`

The line starts with the mod's name, then `hooks module did not load:`, the file, and `code nested too deep to scan: more than 2000 scopes`. A file in a hooks module can't nest scopes, such as functions, blocks, and loops, more than [2,000 deep](/docs/en/plugins/mods/reference#limits). [`claude plugin validate`](/docs/en/plugins/mods/create#check-what-claude-code-reads-from-your-mod) reports the same reason.

Rewrite the code so its scopes nest less deeply.

### `the engine ran out of stack linking the file and its imports`

Code in the hooks module is nested too deeply, or its chain of imports is too long, for Claude Code to load it. The line starts with the mod's name and `hooks module did not load:`, then gives a file's name and this reason.

In that file and the files its imports reach, find the most deeply nested code and rewrite it to nest less, or shorten the chain of imports. If you didn't write the mod, ask its author to fix it.

### `the parser stopped` or `the engine ran out of stack loading the file`

Code in one file of the hooks module is nested so deeply that Claude Code ran out of stack reading it. The line starts with the mod's name and `hooks module did not load:`, then gives that file's name and one of these reasons:

* `code nested too deep to scan (the parser stopped: <message>)`
* `the engine ran out of stack loading the file (code nested too deep): <message>`

The reason gives no line number and doesn't say what kind of code is nested, so look through the file yourself for its most deeply nested part. Rewrite that part to nest less. If you installed the mod and didn't write it, ask its author to.

### No mod loads in a directory you opened for the first time

You haven't answered the trust prompt for the directory.

Start an interactive session in that directory with `claude`, and accept the trust prompt it opens with.

### No installed plugin loads at all

You started Claude Code with `--safe-mode`.

Start without the flag.

### Claude Code stops asking to enable hot reloading

Claude writes a mod in an interactive session, nothing loads, and Claude Code doesn't ask again [whether to enable hot reloading](/docs/en/plugins/mods/create#ask-claude-for-a-mod). If the question ends three times without an answer picked, hot reloading stays off. For example, the question ends that way when you set [`askUserQuestionTimeout`](/docs/en/settings-reference#askuserquestiontimeout) and the time passes before you answer. That setting applies here because Claude Code asks in the same [question dialog that `AskUserQuestion` uses](/docs/en/tools-reference#question-auto-continue-timeout). A question you dismiss yourself doesn't count toward the three.

To run the mod, [copy its directory out of the mods folder](/docs/en/plugins/mods/create#use-the-mod-in-other-sessions), then in your shell start a new session with `--plugin-dir`, as in `claude --plugin-dir ~/mods/git-branch`.

## A hook is skipped or a mod is unloaded

### `hook skipped`

The line names the mod and the event, then says `hook skipped:` and a reason, as in `first-mod: tool.call hook skipped: threw Error: boom`. A hook threw, exceeded its [time limit](/docs/en/plugins/mods/reference#limits), or returned a result of the wrong shape. The line appears once for each event and kind of failure until the mod reloads.

Fix the error. The debug log has a line for every occurrence.

### `call refused` or `result withheld`

Either line means Claude Code couldn't copy a value to or from a hook that checks an action, such as a `tool.call` hook. Match the [transcript or debug log line](#find-out-why-a-mod-does-nothing) to see whether the action ran:

* `call refused`: Claude Code refused the action in your hook's place
* `result withheld`: what the tool did stays done, and Claude reads a note in place of its result

What Claude gets back can include `could not be given to a hook that checks it` or `a hook that checks this result could not hand back its answer`.

If the line includes `could not be given its argument`, your hook didn't run, so leave it as it is. If it includes `is not plain data: nesting deeper than 28000 levels`, reduce the nesting in the values your hook returns or passes on.

### `no command.run hook answered it` or `no answer came back`

If you run a command your mod added and see a reply such as `first-mod registered /tally but no answer came back`, check for these causes:

* **No hook answered the command**: the module has no `command.run` hook, the hook's [filter](/docs/en/plugins/mods/events#filter-which-events-a-hook-handles) names a different command, or the hook returned `next(e)`
* **Claude Code skipped the hook**: [`hook skipped`](#hook-skipped) lists the reasons. Passing `focus: false` to [`$.ui.open`](/docs/en/plugins/mods/interface#open-a-pane-at-the-right-time) is one way to get there.

If the module already has a `command.run` hook for the command, look for a `hook skipped` line that names `command.run`, which gives the reason. A [test](/docs/en/plugins/mods/test) that runs the command fails with the same reason.

### `it crashed the hooks worker`

The line starts with the mod's name, as in `first-mod was unloaded: it crashed the hooks worker`. Installed mods share one worker thread. The worker stopped responding or crashed, and Claude Code traced that to this mod and unloaded it. A hook that blocks the thread, such as a loop that never awaits, is one cause.

Fix the hook.

### `its session.start ran again in a fresh copy`

The line starts with the mod's name and names a `$.prompt.submit`, `$.command.run`, or `$.agent.spawn` call, as in `first-mod: its session.start ran again in a fresh copy; the $.prompt.submit call it had already made was not made again`. Claude Code loaded the mod's module again, for example after the hooks worker crashed and was replaced, and the fresh copy's [`session.start`](/docs/en/plugins/mods/reference#session) hook ran. The call the line names resolved with the result of its first run instead of running again, so your mod doesn't submit the prompt, run the command, or start the subagent twice. The rest of the hook ran as usual.

There's nothing to fix.

Before v2.1.292, the call ran a second time, so the prompt was submitted, the command run, or the subagent started twice.

### `This mod's change didn't load` or `the earlier version is no longer running`

A change to a [mod Claude wrote in this session](/docs/en/plugins/mods/create#ask-claude-for-a-mod) couldn't load. The transcript line starts with the mod's name and ends with the reason:

* `This mod's change didn't load, so the earlier version is still running: <reason>.`
* `This mod didn't load, and the earlier version is no longer running: <reason>.`

Claude doesn't see this line, so paste it into your next message when you ask Claude for a fix.

### `reload failed`

Match the line to find out whether your mod's last working version is still loaded:

* `reload failed, the previous version stays loaded: <reason>`: your mod keeps running its last working version. If your change still fails to load the next time Claude Code reloads all plugins, such as when you run `/reload-plugins`, the last working version unloads.
* `reload failed: <reason>`: run `/plugin` at the Claude Code prompt, and widen the terminal if the [`mods active` line](/docs/en/plugins/mods/overview#see-which-mods-a-session-loaded) cuts off names. If it names the mod, its last working version is still loaded. If it doesn't, or there's no such line, no version is.

Fix what the reason names and save your change. A `reloaded` line shows that it loaded.

### `$.agent.register refused: the hooks module that made the call is no longer loaded`

The line starts with your mod's name, as in `first-mod: $.agent.register refused: the hooks module that made the call is no longer loaded (it was reloaded or removed)`, and the agent isn't registered. Your mod was reloaded or unloaded before the call. A reload loads a fresh copy of the hooks module, and this call came from code still running in the old copy, such as a hook that hadn't returned yet.

If that hook doesn't catch the rejection, it fails and Claude Code [skips it](#hook-skipped). To register the agent from the copy that stays loaded, make the call in your [`session.start`](/docs/en/plugins/mods/api#add-a-command-or-a-tool) hook, which runs again in each fresh copy after a reload.

### `mods that run in the hooks worker are off for this session`

The line reads `hooks: mods that run in the hooks worker are off for this session: it crashed 3 times`. The worker stopped three times and Claude Code couldn't trace the stops to one mod, so it unloaded every mod that isn't built in, including mods your organization installs. This line reaches the transcript in every interactive session.

Run `/reload-plugins` to load them again.

## A tool call is denied

The mod loaded and its hooks run, and a tool call it touched is refused.

### `a hook changed this call's input after the model wrote it`

In auto mode, a denied tool call gives this reason. A hook changed the tool call's input after the [server-side classifier](/docs/en/permission-modes#server-side-classifier-review) reviewed it, so that review doesn't cover what would run. The hook can be a mod's [`tool.call`](/docs/en/plugins/mods/events#guard-or-change-a-tool-call) or [`turn.step`](/docs/en/plugins/mods/events#follow-a-turn) hook, or a [`PreToolUse`](/docs/en/hooks#pretooluse) settings hook. The message doesn't say which.

The message tells Claude to issue the call once more as recorded. If that's denied too, the hook changes the input every time, so turn off the mod or hook, or leave auto mode and approve the call yourself.

> [!NOTE]
>
> In [some interactive terminal sessions and VS Code sessions](/docs/en/hooks#pretooluse-updatedinput-in-auto-mode), the same denial gives the reason `a hook changed this call's input after auto mode reviewed it`. The repeated call there carries the mod's first change, and a `tool.call` hook still runs on it, but a further change is dropped. You don't need to change your mod unless Claude tells you in its reply that [auto mode couldn't check the call](/docs/en/errors#hook-changed-input-after-review).

## A toast appears after a turn is stopped

### `stopped · type a message to continue`

This toast means that after you stopped the turn, for example with Esc, a mod tried to start work on its own and Claude Code didn't let it. Nothing needs fixing. After your next message, mods can start work again and [some of that work comes back](/docs/en/plugins/mods/api#work-your-mod-started-before-the-interruption) on its own. If what you expected from the mod doesn't come back, ask for it again or run the mod's command again.

If you wrote the mod, see [Calls and background work after the user interrupts a turn](/docs/en/plugins/mods/api#calls-and-background-work-after-the-user-interrupts-a-turn).

## A drawing doesn't appear or respond

The mod loaded, and its pane, band, toast, or controls don't behave as you expect.

### Another mod's band shows and yours doesn't

Each mod that draws above the prompt gets its own row, so when yours is missing while another's shows, check for these causes:

* **Your tree doesn't validate**: [write a debug log](#read-the-debug-log), search it for [`ui.render hook skipped`](#a-pane-or-band-is-empty) or [`does not validate`](#ui-render-refused), and fix what the line names.
* **The rows together exceed a limit**: [write a debug log](#read-the-debug-log) and search it for `past the limits of the band`. The rows [share one tree's limits](/docs/en/plugins/mods/reference#limits), so draw a smaller tree, or ask the other mods' authors to.
* **Another mod hides or draws over your row**: if the log has none of these lines, [turn off](/docs/en/plugins/mods/overview#turn-mods-on-or-off) the other mods one at a time. If your row comes back, ask that mod's author to change it.

Before v2.1.323, all mods shared one drawing in the band. A mod that ran [before yours](/docs/en/plugins/mods/events#the-order-mods-run-in) replaced your drawing when it returned a tree without the result of `next(e)` in it. Update Claude Code, or ask that mod's author to make these changes:

* **Keep later mods' drawings**: put the result of `await next(e)` among the children of a `Box` in its tree
* **Keep the tree valid**: don't give that `Box`, or any `Box` around it, a `width`, `height`, `minWidth`, `minHeight`, `position`, `top`, `left`, `right`, `bottom`, `display`, or `overflow` prop

### A pane or band is empty or shows Claude Code's usual content

The [tree](/docs/en/plugins/mods/interface#build-a-tree-from-elements) your hook returned didn't validate. A [`hook skipped`](#hook-skipped) line [in the transcript or the debug log](#find-out-why-a-mod-does-nothing) names your mod and the reason, as in this one for a `Box` in a pane:

```text theme={null}
first-mod: ui.render hook skipped: returned the wrong shape (a tree Pane refuses: Box prop "flexDirection" must be one of row, column, row-reverse, column-reverse)
```

Fix what the reason names. If the reason is cut short, [write a debug log](#read-the-debug-log) and search it for `a hook returned a tree that does not validate` to read the rest.

If the line instead says `refused:` right after the site's name, as in `ui.render (Pane) refused:`, see [A `ui.render` line says `refused`](#ui-render-refused).

### A `ui.render` line says `refused`

`ui.render (<site>) refused:`, or `ui.render (<site>): the chain settled on a tree that does not validate` in the [debug log](#read-the-debug-log), means the [tree](/docs/en/plugins/mods/interface#build-a-tree-from-elements) at that site exceeds a [size limit](/docs/en/plugins/mods/reference#limits). Either line names the [render site](/docs/en/plugins/mods/reference#render-sites) and then the reason.

Change the mods that draw at that site so their [`ui.render`](/docs/en/plugins/mods/reference#interface) hooks return smaller trees, or ask their authors to. If the transcript line starts with `hooks`, more than one loaded mod has a `ui.render` hook for that site, so check each of those mods' trees. For rows above the prompt that don't fit the band's limits together, the line reads:

```text theme={null}
hooks: ui.render (AbovePrompt) refused: a row past the limits of the band; nothing was drawn
```

Despite that ending, the rows that fit still draw.

Before v2.1.307, a `refused:` line for any site reported any tree that didn't validate, and for `Pane` and `AbovePrompt` it ended `; the engine drew its own`. On those releases, fix what the reason names.

### `needs a key`, `is drawn twice`, or `key each once`

An element in the tree your `ui.render` hook returns has no valid [`key`](/docs/en/plugins/mods/interface#which-controls-need-a-key), or two elements share one. The following messages each have a fix:

* **`<Input> needs a key` or `<Select> needs a key`**: the element has no `key` prop, or its `key` is empty or isn't a string, as in `key: 3`. Give it a non-empty string as its `key`.
* **`<Button> needs a key`**: give the button a non-empty string as its `key`
* **`is drawn twice; each takes its own key`**: two elements of the kind the message names have the same `key`, as in `Input "size" is drawn twice; each takes its own key`. Give each element its own `key`.
* **`key each once` from `press` in a [test](/docs/en/plugins/mods/test#test-a-drawing)**: the drawing has more than one button with the key you passed. Buttons with the same label and no `key` prop share that label as their key. Give each button its own `key`.

### A `ui.render` line says `threw while drawn`

The line names the [render site](/docs/en/plugins/mods/reference#render-sites), then says `threw while drawn:` and the error, as in `first-mod: ui.render (ToolUse) threw while drawn: <error>; the engine drew its own`. Claude Code hit that error while drawing the tree your [`ui.render`](/docs/en/plugins/mods/interface#pick-where-to-draw) hook returned, or while drawing the site from the [`props` your hook passed to `next`](/docs/en/plugins/mods/interface#change-what-claude-code-already-draws). The ending `the engine drew its own` means the site shows Claude Code's usual content.

Read the error and fix the value in your hook that caused it.

Before v2.1.289, this error in a transcript row ended the session with [`Claude Code exited after an unrecoverable interface error`](/docs/en/errors#exited-after-an-unrecoverable-interface-error).

### `the module failed without a message`

A [`Client`](/docs/en/plugins/mods/interface#when-a-client-fails) failed with an error that has no message, such as `throw new Error()`. The line in its place reads like `my-mod: Client client/spinner.js: the module failed without a message`.

Find the throw in your `Client`'s code and give the error a message. The line then shows that message.

Before v2.1.289, the line showed `Error` as the reason instead.

### `$.ui.open` runs and no pane appears

Check the call's result. When `isPlaced` is `false`, the start of `reason` says why, as in these cases:

* **`unasked below`**: open the pane from a command or a button, or use [a wider terminal](/docs/en/plugins/mods/interface#when-a-pane-waits-for-a-wider-terminal).
* **`no-surface`**: nothing is attached to draw on, as in a `claude -p` or Agent SDK run. From a `command.run` hook, return `{ text }` instead.

### A toast doesn't appear

Your mod calls [`$.ui.toast`](/docs/en/plugins/mods/api#show-something-without-starting-a-turn) in an interactive terminal session and you don't see the toast. To confirm that the call ran, look in the [debug log](#read-the-debug-log) for a line with your mod's name and the toast's text, as in `$.ui.toast (first-mod): build finished`. Then check for causes such as these:

* **The line for the call is missing**: look for one that says why Claude Code refused the call, as in `first-mod: $.ui.toast dropped: timeoutMs is a whole number of ms, 1 to 60000`.
* **A pane is holding toasts**: your mod or another one passed [`holdToasts`](/docs/en/plugins/mods/interface#hold-toasts-behind-a-dialog) when it opened the pane that's showing. Close the pane to end the hold. If the pane is yours and is meant to stay open, remove `holdToasts` from its `$.ui.open` call and open the pane again.
* **The toast is under the prompt**: in the [classic renderer](/docs/en/fullscreen#enable-fullscreen-rendering), look at the right under the prompt. A toast there is one line that starts with the mod's name, rather than a box at the top right.
* **Your mod raised a newer toast**: in the classic renderer, a newer toast from your mod can take the place of one that's showing or waiting to show. The debug log has another line for the older toast, which ends with `gave way, cut short` when it was showing, or `gave way, unseen` when it never appeared. To show both messages, put them in one toast.
* **The toast ran out of time undrawn**: in fullscreen rendering, Claude Code draws at most three toasts at a time, so a toast can run out of time before it's drawn. The debug log has another line for that toast, which ends with `left the stack, never drawn`. When your mod raises several at once, put the messages in one toast.

Before v2.1.290, Claude Code dropped a toast raised within two seconds of the last one it showed for your mod, and the debug log line for the dropped toast said `within 2000ms of the last; dropped`.

### The band shows `plugin panel hidden`

The band is [collapsed](/docs/en/plugins/mods/interface#when-the-user-collapses-the-band). It collapses when you press Ctrl+X then Ctrl+A, or the keys you bound in their place, and in [fullscreen rendering](/docs/en/fullscreen) when you click the `[-]` on its first row. It stays collapsed until you expand it or start Claude Code again, and meanwhile no hotkey or `action` binding presses a button in it.

To expand the band, press the keys the row names, Ctrl+X then Ctrl+A by default, or in fullscreen rendering click the row.

### Hotkeys do nothing

Your pane or band doesn't have keyboard focus, your button is in a collapsed band, another mod uses the same key, or the drawing is in the VS Code extension.

* **No keyboard focus**: press Ctrl+X then Tab or, in [fullscreen rendering](/docs/en/fullscreen), click the pane or band. To have the pane take focus when it opens, open it with `focus: true` from a command.
* **The button is in a collapsed band**: the band shows one dim row that starts with `▸ plugin panel hidden`. Press the keys the row names, Ctrl+X then Ctrl+A by default, to [expand it](#plugin-panel-hidden).
* **Another mod's row in the band uses the same hotkey**: in the terminal, the key presses neither button. To check, [turn off](/docs/en/plugins/mods/overview#turn-mods-on-or-off) the other mods that draw rows, one at a time, until the key works. Change your button's `hotkey`, or ask that mod's author to change theirs.
* **In the VS Code extension, where buttons have no hotkeys**: click the button, or press Enter on it once it has focus

### A drawing works in the terminal and not in the Desktop app or VS Code

Either that app doesn't draw the site or element, or the session is one where the VS Code extension draws nothing for mods. The mod's other hooks still run. Check for these causes:

* **The site or element isn't drawn in that app**: look up your site in the [render sites](/docs/en/plugins/mods/reference#render-sites) table and your elements in the [elements](/docs/en/plugins/mods/interface#build-a-tree-from-elements) table. For an element the app lacks, check `e.surface` in the hook and return a tree the app can draw.
* **The VS Code extension is older than 2.1.299**: the chat panel draws for mods from extension version 2.1.299. Check the version in VS Code's Extensions view and update the extension there.
* **The extension is older than 2.1.304 and the session doesn't fetch feature flags**: update the extension, or run `claude` in VS Code's integrated terminal instead. Sessions on Amazon Bedrock, Google Cloud's Agent Platform, or Microsoft Foundry skip the fetch. For the others that skip it, such as a [Claude apps gateway](/docs/en/claude-apps-gateway) session, see [Features that need feature-flag fetching](/docs/en/env-vars#features-that-need-feature-flag-fetching).

## An audio clip doesn't play

If [`$.audio.play`](/docs/en/plugins/mods/reference#look-up) is silent in a [cloud session](/docs/en/claude-code-on-the-web) in the Desktop app's Code tab, check whether sound is off, whether the window has focus, and whether the call rejects:

* **Sound is off**: once the app receives a clip, a speaker button appears in the session's title bar. If the button is crossed out, select it to turn on sound, then trigger the clip again.
* **The window doesn't have focus, or a permission prompt or question is waiting**: a clip that starts then is skipped unless it loops. Click in the window or respond, then trigger the clip again.
* **The call rejects**: catch the error and pass `error.message` to [`$.ui.log`](/docs/en/plugins/mods/api#show-something-without-starting-a-turn), then fix the cause it names. If the message includes `the app that shows this session can't play the clip`, convert the clip to a PCM WAV file of at most 1 MiB.

If the clip stays silent after these checks, or the speaker button is missing, follow [Find out why a mod does nothing](#find-out-why-a-mod-does-nothing).

## An edit or a value is lost

The mod runs, and a change you made or a value it kept isn't there.

### Your edits don't take effect

If your plugin was [copied at install](/docs/en/plugins/loading#in-place-and-copied-plugins), Claude Code runs that copy.

Develop with `--plugin-dir` pointed at your working copy, as in `claude --plugin-dir ./first-mod`.

### A value resets when the module reloads

Module-level variables are re-initialized on each reload.

[Keep the value in `$.state` or `$.store`](/docs/en/plugins/mods/interface#keep-state).

### A value resets after `/clear`, `/resume`, or `/branch`

A value resets, or a saved value is replaced by its default. Each of those commands resets `$.state` to its defaults, and `session.start` doesn't fire again.

[Load the saved value again](/docs/en/plugins/mods/interface#load-a-saved-value-again-after-clear) in a `classic.SessionStart` hook.

### A key your `settings.read` hook returns doesn't take effect

If you return permission rules or `env` when [Claude Code reads settings](/docs/en/plugins/mods/events#settings-read-hook), the rules aren't checked on tool calls and the `env` entries don't become environment variables. Use a [settings file](/docs/en/settings) for both, or [`$.env.set`](/docs/en/plugins/mods/api#reach-files-processes-and-the-network) for `env`.

For another key, check [which mods get `settings.read` and from which version](/docs/en/plugins/mods/events#settings-read-hook), then search the [debug log](#read-the-debug-log) for `settings.read` and look for one of these lines:

| Log line | Meaning and step |
| :- | :- |
| `settings.read hook skipped`, after your mod's name | Your hook failed. [Fix the error the line reports](#hook-skipped). |
| `settings.read bypassed by cc-plugin-sec-default`, on a line that names your mod ahead of it | The [built-in guard](/docs/en/plugins/mods/admin#know-what-happens-by-default) skipped your hook. Ask your organization's administrator to [install the mod as one of the organization's mods](/docs/en/plugins/mods/admin#install-your-organizations-mods). |
| `settings.read: the answer for <key> is no value the key can hold` | Claude Code refused the value a hook returned for that key. The hook may be yours or another mod's. Follow [the step for your case](#settings-read-key-refused). |
| `settings.read: the merge never settles for <key>` | The keys the line names keep the settings sources' values. Set them in a settings file. |
| `answered settings.read without next()`, after a mod's name | If the named mod [runs before yours](/docs/en/plugins/mods/events#the-order-mods-run-in), your hook didn't run when that line was logged. [Turn that mod off](/docs/en/plugins/mods/overview#turn-mods-on-or-off), or if you're in an organization that deployed it, ask your administrator to. |
| `settings.read: refused to the engine` | Claude Code's request for settings was refused, so your value didn't apply. [Find what refused it](#settings-read-refused). |

If no line explains the key, check the mods that run before yours for a `settings.read` hook that [changes the key](/docs/en/plugins/mods/events#settings-read-example). Turn that mod off, or if you're in an organization that deployed it, ask your administrator to. If no hook does, set the key in a settings file.

### `the answer for <key> is no value the key can hold`

This [debug log](#read-the-debug-log) line means Claude Code refused the value a [`settings.read`](/docs/en/plugins/mods/events#settings-read-hook) hook returned for the named key, and that key alone:

```text theme={null}
settings.read: the answer for <key> is no value the key can hold; the settings' own value stands
```

The value returned for the named key didn't fit that key's schema, for example by type or by range.

* **Your value doesn't fit the key's schema**: return one the key's [settings reference](/docs/en/settings-reference) entry allows.
* **Your value fits**: the value that doesn't fit came from another mod's `settings.read` hook. To find that mod, follow [the steps to turn off mods one at a time](#settings-read-refused). Search each new log for this line instead of `refused to the engine`.

While the value doesn't fit, the key keeps the value merged from the settings sources before any hook answered. The line calls it the settings' own value.

### `settings.read: refused to the engine`

This [debug log](#read-the-debug-log) line means Claude Code's [request for settings](/docs/en/plugins/mods/events#settings-read-hook) was refused, so it discarded every hook's value.

If a `settings.read` hook refused with [`{ deny: reason }`](/docs/en/plugins/mods/events#settings-read-returns), the line shows that hook's reason:

```text theme={null}
settings.read: refused to the engine (engine: $.settings.read: <reason>); the settings' own values stand
```

Search your code for the reason in the parentheses:

* **Your code has it**: your hook refused the request. Make it return `{ value }` when [`next.origin`](/docs/en/plugins/mods/events#settings-read-origin) shows that Claude Code is reading settings.
* **Your code doesn't have it**: [turn off](/docs/en/plugins/mods/overview#turn-mods-on-or-off) your other mods one at a time, or if you're in an organization that deployed one, ask your administrator to. After each:
  1. Start the session from your shell with `claude --debug-file ./settings-read-2.log`, followed by the flags it started with. Use a new path each time.
  2. Search that file for `refused to the engine`.
  3. If the line is there, turn off the next mod and repeat. If it's gone, the last mod you turned off refused the request, so keep it off.

If the line stays with no other mod left, set the keys your hook returns in a [settings file](/docs/en/settings). Its values still apply while this line appears.

## Read the debug log

The debug log has a line for every module Claude Code loads or refuses, every hook that fails, and every result it refuses, so it's where to look when the transcript shows nothing. To write one, in your shell start Claude Code with `--debug`, or with `--debug-file <path>` to choose where it goes:

```bash theme={null}
claude --debug-file ./mod-debug.log --plugin-dir ./first-mod
```

In another terminal, follow the file and filter for your mod's name:

```bash theme={null}
tail -f ./mod-debug.log | grep first-mod
```

A mod that loaded has a line that names it and lists the events it handles. A mod loaded with `--plugin-dir` appears under its name followed by `@inline`:

```text theme={null}
hooks module first-mod@inline loaded (worker, environment 2, tier user); events: session.start,tool.call,command.run,ui.render
```

To write your own lines in the log, call [`$.ui.log`](/docs/en/plugins/mods/api#show-something-without-starting-a-turn) with a second argument, as in `$.ui.log('message', { to: 'debug' })`. Without the second argument, `$.ui.log` adds a dim line to the transcript.

## Next steps

* [Test a mod](/docs/en/plugins/mods/test): catch problems before they reach a session
* [Troubleshoot plugins](/docs/en/plugins/troubleshooting): problems with installing and loading a plugin that aren't specific to mods